Loading

Add examples to a prompt

Put a few examples in your prompt to show Claude the format and tone you want.

7 minClaude Platform

Suppose a coworker will answer emails in your name while you're on vacation. You could describe how you write, but it's easier to share a few replies you've sent. Your coworker can read those replies and match your style. Examples in a prompt help Claude in the same way.

A small coffee company has an app that uses Claude to draft replies to customers' reviews. Each reply should sound like Sam, who works for the company and roasts the coffee. Sam checks each reply before it's posted. Sam's own replies are short, like this one to a customer who liked the Kenya coffee but waited nine days for it:

Nine days is too long. Sorry. Glad the Kenya held up.
Sam

At first, the company's prompt only describes Sam's style: "Write two or three short sentences of plain text, signed Sam. Keep it friendly and down to earth." Another customer loved a coffee called Guji, even though the bag split open and spilled beans in the box. Here's Claude's reply to that customer:

Thanks for giving the Guji a go, and I'm really glad you enjoyed it. Sorry the bag split on the way to you, that's not how it should arrive. I'm taking a hard look at how we seal and pack our bags so it doesn't happen again.

Sam

That reply is friendly, but Sam would say less. The company could keep rewriting the description, but a style is hard to put into words. So the company keeps the description and adds four of Sam's replies to the prompt, each with the review that Sam answered. Now Claude's reply to the same customer sounds like Sam:

A split bag is on us, and I'm sorry. Glad the Guji still tasted good once you gathered it up.
Sam

To get the format and tone you want, show Claude a few examples of good replies.

What examples look like in a prompt

Each example has two parts: a message that Claude might need to answer, and the reply you'd want back. In the coffee company's prompt, each example is a customer's review and Sam's reply.

A good place for examples is between your instructions and the new message that Claude should answer. Here's the part of the coffee company's prompt that comes after the description of Sam's style. The three dots stand for two more examples:

text
Each example shows a review and the reply Sam posted. Match Sam's
voice and length.

<examples>
<example>
Product: Kenya AA, ground
Rating: 4 out of 5
Review: Great coffee, but it took nine days to get here.

Nine days is too long. Sorry. Glad the Kenya held up.
Sam
</example>
<example>
Product: House Espresso, ground
Rating: 3 out of 5
Review: Meh.

Fair enough. Tell me how you brew it and I'll point you at a better bag.
Sam
</example>
...
</examples>

Write the reply to this review:

{review}

Here's what each part of the prompt does:

  • What to match: "Match Sam's voice and length" tells Claude which qualities of Sam's replies to copy.
  • Tags: These labels in angle brackets help Claude tell the examples apart from your instructions. A pair of <example> tags goes around each example, and a pair of <examples> tags goes around the whole set.
  • Examples: In each one, the customer's review comes first. Sam's reply comes after a blank line.
  • The new review: The app replaces {review} with the review that Claude should answer.

Choose your examples

Claude can copy anything your examples have in common. Sam's replies are all short, so Claude's replies come out short too. But if all of Sam's replies ended with a brewing tip, Claude might offer a tip to a customer who didn't ask for one.

So keep the format and tone the same in every example, and vary everything else. Here's how to choose good examples:

  • Use three to five examples. That's how many Anthropic's prompting guide recommends. With only one example, Claude might copy that example too closely.
  • Include different kinds of messages. Choose messages like the ones Claude will answer, such as a complaint, a compliment, and a question. If every example answers a complaint, Claude might apologize to a happy customer.
  • Include an unusual message. An example can show Claude what to do with a hard case, such as a review that says only "Meh."
  • Take out anything you don't want copied. Read all the replies together, and look for anything that repeats by accident, such as a brewing tip in every reply.

Pick a set of examples and a new review below to see how Claude's reply changes.

Loading
Quick check

A property manager uses Claude to draft replies to tenants' emails. The prompt has four examples of replies that the manager wrote on a phone, so each one ends with "Sent from my phone." Now some of Claude's replies end that way too. What's the best fix?

Where to go next

Now you can add examples to a prompt of your own. Choose a prompt where the format or tone of Claude's reply matters.

  1. Write three to five examples. In each one, pair a message that Claude might need to answer with the reply you want.
  2. Wrap the examples in tags, and add them to your prompt. Include a line that tells Claude what to match.
  3. Send the prompt a few times, each time with a message that isn't in your examples.
  4. Check the format and tone of each reply. Also check that Claude didn't make anything up or copy other details from your examples.

Checking a few replies is a good start. To test your prompt on many more messages, use an eval, which is a test that measures Claude's replies against goals you set. The Introduction to evals course shows you how.