Describe an interactive page your work needs, like a tracker, a quiz, or a planner, and Claude builds a working first version that opens beside your conversation. The page Claude builds this way, from scratch for your request, is a custom artifact. Each artifact also has its own link, so you can share it with your team and work in it together.
From there, ask Claude to:
- Change it, in the conversation or in a comment you leave on the page.
- Save what people enter, so your team works together in one artifact.
- Use your connected tools, like Google Calendar or Asana, to bring live information into the artifact.
- Add Claude to the artifact itself, so people can use Claude inside it.
What are custom artifacts and when would you use them?
Claude has named kinds of artifacts for common work, like documents, presentations, and designs. When your work fits none of them, ask for a custom artifact, such as an interactive tool or an intake form. You can specify which kind you want in your request, or describe the work and Claude picks what fits the task.
| Kind of artifact | Best for |
|---|---|
| Claude Docs(opens in new tab) | A document that you, your teammates, and Claude all write in at the same time |
| Claude Slides(opens in new tab) | A deck built from your conversation, to edit slide by slide and present from inside Claude |
| Claude Design(opens in new tab) | A design or clickable prototype in your brand's colors and type |
| Claude Sheets(opens in new tab) (beta, paid plans) | A spreadsheet with formulas that you, your teammates, and Claude edit together, like a budget or a forecast |
| Claude Whiteboards(opens in new tab) (beta, paid plans) | A shared board for mapping out ideas with your team and Claude, like planning a launch or running a retro |
| Claude Data(opens in new tab) (paid plans) | A dashboard of charts and numbers from your data, for quick, exploratory questions |
| Claude Motion(opens in new tab) (beta, Team and Enterprise) | An animated explainer, chart, or product walkthrough |
| Custom artifact | An interactive page built for your request, like a tracker or an intake form, that can save what people enter |
Collaborate with your team in Claude artifacts(opens in new tab) shows several of them open in Claude.
Create your first custom artifact
Start in any conversation with what you want to do, then build on what Claude gives you.
- Describe what you want to do. Say what it's for and, if a problem is behind it, what gets in the way, like "I want one place to see which launch tasks are behind, because right now they're spread across three spreadsheets."
- Let Claude interview you. Claude often asks a few questions first, such as who will use it and what it needs to show. If it doesn't, ask it to.
- Ask Claude to build it. When the idea is clear, ask for it directly, for example "Build this as an artifact."
The artifact opens beside your conversation. It's also saved on the Artifacts page in the sidebar, so you can open it again later on the web, the desktop app, or the mobile app.
Customize your artifact further for you and your team
Once Claude has built your artifact, you can improve or add additional features just by asking Claude. Saving entries and using connected tools need a paid plan(opens in new tab).
Change what Claude built
- A change to the whole artifact: Ask in the conversation, for example "Group the priorities by owner instead of by day."
- A change to one part: Click Comment, click the spot, write your request, and keep Send to Claude checked.
- Before a big change: Choose Duplicate from the artifact's title menu, so you can compare the two or go back.
Save what people enter
Saved entries are still there the next time anyone opens the artifact, even after Claude changes it.
- To save entries within your artifact, tell Claude what the artifact should keep.
- Each artifact has a storage limit, which the Help Center(opens in new tab) lists.
Use your connected tools in the artifact
An artifact can read from tools you've connected, like Asana, Google Calendar, or Slack, and make changes in them.
- To connect a tool to your Claude account, like your calendar, email, or drive, see connecting your tools to Claude(opens in new tab).
- Each person connects their own tools(opens in new tab), even on a shared artifact. For live data, the artifact uses their connections, not yours. Anyone who can open the artifact can see any data Claude copied into it from your tools, so check it before you share.
Add Claude to your artifact
Ask in the conversation to add Claude to your artifact, and people can use Claude inside it, with nothing to set up. Each person's use counts toward their own plan, like any other message.
Download and upload files in the artifact
An artifact can give people a file to save, like a spreadsheet or PDF of the entries. For example, try asking Claude, "Add a button that downloads this week's priorities as a spreadsheet."
People in your organization who can edit the artifact can also upload files to it, such as images, PDFs, or spreadsheets saved as CSV.
Ask Claude about your team's entries
Once an artifact saves entries, you can ask Claude about them in the conversation, or ask Claude to change the saved entries.
- For example, before a meeting, ask "Summarize what the team added this week."
- To fill a new tracker, attach a spreadsheet and ask "Load these forty rows into the tracker."
- At the start of a month, ask "Clear last month's entries."
Share your artifact with your team
Share your artifact with your team, and you can all view and edit the same one.
- Click Share and add your teammates by email, or share it with everyone in your organization and send them the link.
- On Team and Enterprise plans, sharing with everyone in your organization lets anyone there open the artifact, even people you didn't send the link to. Check what's in the artifact first, including saved entries. If only a few people should see it, share it with just those people.
- On Team and Enterprise plans, an artifact shared with everyone in your organization may also show on Explore(opens in new tab) (in beta), a page on the web and in the desktop app where coworkers browse shared artifacts. To keep yours off that page, turn off Show on Explore in Share. Coworkers then need the link to find it.
- People in your organization who can open the artifact can usually duplicate it too. Their copy includes the saved entries they could see when they made it, and they keep that copy if you stop sharing.
- To let teammates in your organization add and change the shared entries alongside you, give them more access in Share. People you add can comment at first.
- To see each other's changes as they happen, without reloading, ask Claude.
- People you share with see the artifact and its comments, but not your conversation with Claude.
To learn more, see Share artifacts(opens in new tab) in the Help Center.
Inspiration for your first custom artifact
The examples below combine saved entries, files, and Claude in different ways. If Explore(opens in new tab) is available in your region and organization, browse it for more ideas and make your own version of an artifact you like.
Reviewers and checkers: Build a submission portal where Claude checks each draft against your voice and writing standards.
Content tools: Build a page where Claude transforms your update for different channels.
Analysis and decision support: Give Claude your context, like your files, and see your options laid out side by side.
Use your artifact outside Claude
When the work has to leave Claude, export your artifact as a file, or build it as software you run yourself.
- As an HTML file: Choose Export in the artifact's title menu and pick HTML. In the exported copy, the parts that save entries, use Claude, or use connected tools stop working.
- As software you run yourself: Ask Claude for its code and build the full version in Claude Code.
More resources
- Read Collaborate with your team in Claude artifacts(opens in new tab) for the other kinds of artifact.
- To make the same kind of artifact again for each project, see how to create a skill through conversation(opens in new tab).
- Read connecting your tools to Claude(opens in new tab) to set up the tools your artifacts use.
- Visit the Help Center for more on artifacts(opens in new tab) and sharing(opens in new tab).
- Artifacts you made in a chat before September 16, 2026 still work, and their published links still open. The Help Center explains how to share or unpublish one(opens in new tab).