Loading

Building a PowerPoint with Claude

Claude for PowerPoint lets you build and edit presentations without leaving the app. You describe what you need, and Claude generates slides that match your brand guidelines. This video walks through the basics: creating a new deck from a prompt, editing slide content, and keeping everything on-brand from the start.

4 minClaude in PowerPoint
Loading