Loading

Building AI-fluent organizations

Three levers drive organizational transformation with AI: the mindsets people hold, the AI-related skills they can use on complex tasks, and the access they have. For leaders building a culture of AI fluency, these levers work as one system.

5 min

When Anthropic asked people what they hoped for with AI, professional excellence topped the list. People get cautious when an AI rollout focuses on what they don't know yet, and they experiment and explore when it builds on what they already do well and applies those strengths to new tools. Whether a rollout can do that comes down to three levers: the mindsets people hold, the skills they build, and the access they have. If you lead that work in your organization, use this framework to set your strategy; the last section gives you three ways to start the conversation with one team.

How AI fluency is changing

Early work on AI fluency catalogued behaviors you can observe in an AI conversation, like clarifying the goal or identifying the audience. While those behaviors remain decent coaching pointers for someone getting started, they're no longer an effective way of measuring AI fluency at scale. Over the last few months, model intelligence has improved so much that AI can now handle some of those behaviors without the user. Organizations seeking transformation should consider three key levers on their journey to AI fluency: mindsets, skills, and access.

The AI fluency ecosystem

Mindsets are what people believe about AI: what it can and can't do, and its place in their work.

Skills are defined as someone's ability to complete complex tasks with AI. You see this as task success: how often the task comes out right. As a person learns to manage context, use skills for repeatable tasks, and automate the right things, their task success goes up.

Access is what people can use, from the models themselves to the features that are switched on in the organization.

Loading

The AI fluency ecosystem isn't a rubric and there isn't a finish line or a “good rating.” Mindsets, skills, and access are interconnected parts of a system.

Mindsets shape people's appetite for experimentation

Mindsets shape whether people experiment. Understanding your organization's mindsets tells you where to focus your efforts. Seven mindsets to look for:

Loading

Given how fast AI is changing, consider this a working list. People often hold several of these at once and move back and forth between them over time. If you only focus on one, start with the third: today's AI is the worst you'll ever use. When people truly believe that, they keep coming back to retest old assumptions and try new things. Where that belief hasn't taken hold, people's ideas of what AI is capable of get frozen in time and innovation stalls.

Skills help people accomplish hard tasks with AI

As people use more tools and strategies, their task success rises. The chart follows one demanding task over fifty attempts: success climbs as the team refines the prompt language and adds a skill so output formatting runs reliably, then again as it adds a rubric so the AI checks its own work and adds adversarial checks for extra validation.

Loading

There is no fixed list of skills. The goal is fixed: the task succeeds.

Access is a compounding stack

Access is the lever an organization controls most directly. Models come first: which ones people can reach, and how capable they are. Harnesses are the scaffolding around a model, such as agents and tool permissions. Surfaces are where AI shows up, from a chat window to the tools people already work in. Features are what's switched on, such as memory, projects or connections to your data. Each layer complements the rest, and mindsets and skills can't compensate for missing access.

Loading

Reflect on your organization

Take a few private minutes with one team in mind. Then use what you notice to pick one of the conversation starters below.

Loading

Where to go next

Here are a few ways you can start the conversation around AI fluency:

  • Mindsets: show the mindsets at a team meeting and discuss which ones are most important to your work
  • Skills: ask people for the hardest task they can complete with AI, and how
  • Access: check what information your AI tools can reach
Loading