Loading

Can you trust what AI tells you?

Ask an AI a question and the answer comes back confident, well-organized, maybe even cited. Can you trust it?

5 min
Loading

Ask an AI a question and the answer comes back confident, well-organized, maybe even cited. Can you trust it? This video asks you to reframe the question from a simple “yes” or “no” to something more nuanced. For example, you wouldn't question your doctor if they recommended eating more carrots, but you'd probably want a second opinion before surgery. Trust in AI works the same way. It's a dial you turn, not a switch you flip. You'll see the two ways answers go wrong: hallucination and sycophancy, and how to set your own level of scrutiny.

Learn more: How AI works