Loading

Choosing a Claude model for work

What each Claude model is for, which one to start with, and how to tell when a different model or effort level would help.

7 minClaude
Loading

Claude comes in four models: Fable, Opus, Sonnet, and Haiku. They differ in capability, speed, and how much of your usage limit they use.

Choosing a model sets how much capability you have to work with, meaning the knowledge, reasoning and judgment Claude brings to your task. While models can be provided context or steered, the model’s overall knowledge base and capabilities are set.

A more capable model is better at handling ambiguity, and at long tasks where one wrong step affects everything after it. On that kind of work it is more likely to get to the right answer, and often in fewer turns. A less capable model answers faster, and it does its best work on specific, more bounded tasks.

For most knowledge work, we recommend starting with Opus. From there, you can adjust two settings, the model and its effort level, to suit the kind of work you do.

Which models you have and how high your limit is both depend on your Claude account plan. Free includes Haiku and Sonnet. Paid plans add Opus and more headroom. How you get Fable depends on your plan: on some it runs on usage credits. At work, your admin can also set which models appear in your menu.

1. Meet the four models

The four models are listed in the order you see them in the model menu.

Loading

2. When to adjust the model or effort

Where to start

Claude Opus is the default model on Pro, Max, Ultra, and Team plans. For most coding and knowledge work, we recommend starting with Opus, then moving up or down based on the scope and complexity of your work, and how much cost and speed matter to you.

Some plans and organizations start you on Sonnet. If that's your default, start there. The same approach applies: raise effort first, then switch to a more capable model if the result still falls short.

What you can adjust

After using the default, you may notice it isn't quite right for some of your work. Claude's results may miss the mark, like missed instructions, unfinished work, or quality below what you need. Or you may be getting more than you need, like longer waits, longer answers, or extra work you didn't request. In both cases, you can adjust two settings, both in the model menu, next to the send button.

  • Model: the model you choose determines the level of capability you are working with. You can switch up to a larger model (like Opus or Fable), or down to a less capable one (like Sonnet).
  • Effort: effort is a signal of how hard you want that model to work. Raise it, and Claude thinks longer, makes more tool calls, and checks more of its work before answering. Lower it, and Claude takes a quicker, more direct pass and comes back sooner. Learn more about effort.

How to adjust

Start at the default, and see what comes back. If a result isn't right, first check that your prompt and files gave Claude what it needed. From there, change one setting at a time, starting with effort, so you can tell what made the difference. Which change to make depends on what you notice:

Loading

How these settings affect your usage

Your usage is counted in tokens, which are small units of text Claude processes. Everything Claude does (reading your prompt, processing files, thinking, writing responses) is measured that way and draws from your usage limit. Both settings affect how fast you use it.

  • Model: the model determines what each token costs. In general, the more capable the model, the more it costs per token.
  • Effort: effort affects how many tokens a task uses. Higher effort means more thorough responses, but takes longer and uses your limits faster.

The cost that matters more is the cost per task. A more capable model often finishes a difficult task in fewer turns. So a more capable model can cost less per task on long or hard work, even though it costs more per token. This is one reason we recommend starting on Opus.

Loading

If you want to use less of your limit, lower effort first. Switching to a less capable model changes both cost and capability. Lowering effort changes cost while keeping the model's judgment and reasoning intact.

3. What this looks like in practice

We recommend choosing the model that fits how you usually work. For most coding and knowledge work, that starts with Opus. If Opus easily handles everything you give it, Sonnet may also be a great fit. If your hardest projects still fall short after you raise effort on Opus, try the same task on Fable and compare the results.

The work itself can give you an early sense. This illustration asks two questions, how long the work would take you without AI and how clear the correct output is. Longer projects and less clear outputs are where a more capable model tends to help most. Still, other factors also matter, like the stakes of your work, how easily you yourself could verify it, or how quickly you need a response.

How would you describe the work?

Move the sliders to describe the kind of work you usually do, and see where it may fall.

Loading

This picture is an illustration to explore. The best way to tell whether a model suits your work is to try it, then look closely at what comes back. Check whether Claude followed your instructions, finished the work, and reached the quality you need. To learn more ways to practice discernment, read How people check Claude's work.

Try it out on your own work

Pick two tasks you've done recently, one bounded and one long, multi-step job. Run both on Opus and on Sonnet, and compare what it took to finish each one.

  1. Decide what a good result looks like before you run anything.
  2. Give both models the same prompt and files, in a new chat, at the default effort.
  3. Keep going until you have a result you would use, and look at how many times you have to steer through follow-up turns or retry.
  4. Compare the difference between the results, one task at a time. Long tasks with more steps and judgment may show clearer gains.

If both got there in about the same number of turns, either model suits work like this, so keep the one you normally use. If one needed fewer, or found something that matters, use that model for work like this.

If you don't have a task in mind, start with a report you've read yourself and run this prompt:

Summarize the attached report in five bullet points, then flag the one claim in it you'd most want a second source for.

Choosing models over time

Claude is always evolving, and so are the types of problems you can hand it. Each new model brings its own strengths, so the tasks worth giving Claude grow and shift with every release. When a new model comes out, try out more ambitious tasks that may have hit a ceiling in the past.

Whenever there is a new model, including a newer version of the one you already use, revisit the tasks you have been doing. See if you can get the same results with the more capable model at a lower effort, which might make those tasks cheaper. Spend a few minutes running your go-to tasks across models.

Learn more