Loading

Choosing between Claude Cowork or Chat

Same Claude, two ways of working. Chat is a conversation you steer turn by turn. Cowork is a delegation: you describe the goal, Claude works across your files and tools, and you come back to a finished result.

5 minClaude Cowork

Claude Cowork gives you an agentic way of working with Claude. Compared to Chat (available on the web, desktop, and mobile), Claude Cowork can run on your computer and complete work across your files, browser, and tools. This tutorial covers when to use it instead of Chat.

Loading

Reach for Chat when you have a one-off question or want a thought partner as you work through a problem. Also consider Chat using when the task is light on context, without a spread of files or sources. You're in the conversation the whole time, and the output is text you'll read or take elsewhere. Chat starts instantly, it's available across Claude apps (web, mobile, desktop app) and it remembers you across conversations through Memory.

Reach for Cowork when there's a clear deliverable and the work touches your files or tools — a document to produce, a spreadsheet to build from a folder of inputs, research to pull together across several places, an action to take in your browser. You'd rather hand off the whole job and review what comes back.

ChatCowork
Your goalStill working it outClear deliverable in mind
The workA few turns of back-and-forthMulti-step, multi-source, or long-running
Your rolePresent for every turnDescribe it once, check back
The outputText you'll read or copyA finished file or an action taken

How a Claude Cowork task runs

Cowork runs on the same agentic engine as Claude Code — the loop that lets Claude plan, work across tools, and check its own output — applied to your files and apps instead of a codebase. A Cowork task can follow these steps:

Loading

In Cowork, you can delegate, but stay in control. Claude's actions show up in the sidebar, you can interrupt and redirect at any point, and it asks for your approval before anything consequential — sending an email, posting a message, changing a file outside your working folder.

What only Cowork can do

  • Access your local folders — Cowork reads and writes files where they are on your computer, with no upload or download step. Give it a folder and the output is saved next to the inputs.
  • Navigate your logged-in browser — with Claude in Chrome connected, Cowork opens pages as you: vendor portals, internal dashboards, forms behind a login.
  • Reach your desktop apps — with computer use enabled, Cowork can open and operate native applications on your machine: edit a PowerPoint, fill a form in a desktop tool, click through software that has no API.
  • Delegate parallel work — when a task has independent parts (research five companies, check every contract in a folder), Cowork runs them at the same time instead of one after another.
  • Run tasks on a schedule — Cowork tasks can run on a schedule you set, so recurring work happens without you starting it.

Get started

Select Cowork in the mode picker on the home page. If you haven't tried Claude Cowork before, install a plugin for your role or pick an ambitious task that spans many steps, files, or sources to get started.