Developers working with Claude Code will eventually run into a cost or usage constraint. Still, developers want to work on the frontiers of model intelligence and often default to the most capable model available.
No matter which model you are using, another important dial for cost and token usage is the effort level. Match the effort to the complexity of the task; cost is what happens when you do not, in either direction.
Effort does not change what the model knows
Effort tells your model how many resources to spend on the task in your prompt. If you set effort to the lowest level, the model will try to achieve the objectives of the prompt with as few resources as possible: fewer tool calls, fewer tokens, and less work overall. If you set effort to the maximum, you are signaling to the model that it can and should use as many resources as it needs to complete the objectives in the prompt.
Effort sets how hard the model works, not how much it knows. The model you choose determines the level of capability you are working with. Effort is a signal of how hard you want that model to work.
When to change the effort
When the effort is too low for the task, the model will likely stop early and come back to you with unfinished work. That is a signal that what you asked is more complex than the effort you allowed for. Then you have to figure out where it left off and prompt again to get it to continue. In the end that can cost more than if you had set the effort level correctly.
When the effort is too high, you may not notice it on every prompt or every task: the model will use more tokens than necessary, the response times will be longer, and you will notice a pattern of overthinking, or of identifying more tasks than you actually assigned. You are sending the signal "what I am describing to you is really complex and difficult," and the model will match that signal and treat the work as that complex.
The default sits in the middle, and it is not arbitrary: it is tuned for each model to the level where most tasks finish without overspending. That is why it is the right place to start.
You adjust down for tasks that you know are simple and should not require a big spend of resources: time, turns, tool calls, or document reads. If you have already run this type of task at the default level, try running it one level lower and see if you notice any difference in quality. If not, keep going down one level at a time until you do.
You go up from the default when you know you are describing something that should take a long time and require a lot of turns and double-checking. The other time to turn the effort up is when the task is something you cannot quickly check yourself, and you want more self-checking from the model as it works. The same rule applies in this direction: go up one level, rerun, and stop when it starts finishing the things you think it should.
Which dial to turn: effort or model?
Change the model only if more effort did not fix the problem. Did the model not know enough, or did it not try hard enough? If it knew enough but did not try hard enough, change effort. If it knew enough but worked too hard, that is also an effort problem. If changing the effort is not fixing it and you are not on the most capable model, that is a sign the model you picked does not have the knowledge, or is not capable enough, for the task.
When you change models, start again at the default
The level names are the same on every model, but the same level does not mean the same amount of work on a different model.
Whenever you choose a model, start the effort at the default and adjust up and down as you need to. Say you try a difficult task with the least capable model available, to see if it can do the job for less. After you dial the effort up as high as possible, the model is still not completing the task at the quality level you need, so you go up a model. Do not leave the effort on max; try again at the default. The more capable model may still complete the task with less effort.
Whenever there is a new model, including a newer version of the one you already use, revisit the tasks you have been doing. See if you can get the same results with the more capable model at a lower effort, which might make those tasks cheaper.
Setting the effort level
You can change effort through any of the following:
For this session only:
--effortflag: pass a level name when launching Claude Code
For this and future sessions:
/effort: run/effortwith no arguments to open an interactive slider,/effortfollowed by a level name to set it directly, or/effort autoto reset to the model default- In
/model: while selecting a model, use the left/right arrow keys to adjust the effort slider - Settings: set
effortLeveltolow,medium,high, orxhighin your settings file - Environment variable: set
CLAUDE_CODE_EFFORT_LEVELto a level name orauto
For one skill or subagent:
- Skill and subagent frontmatter: set
effortin a skill or subagent markdown file to override the effort level while it runs
A level you set with /effort persists into your next session, so use the --effort flag when you want a level for one run only. Max uses enough resources that Claude Code makes it session-only unless you set it through the environment variable, so you cannot leave it on by accident.
Ultracode is not an effort level. It is a Claude Code setting that, for substantive tasks, has Claude orchestrate dynamic workflows(opens in new tab), fanning work out to multiple agents. It works at whichever effort level the session runs at.
When more than one method sets the effort, the one nearest the top of the order below wins.
Whatever wins above, your organization may cap it. On Enterprise plans an admin can set a maximum effort level per model(opens in new tab). Levels above the cap do not appear in the /effort picker, and if you ask for one with /effort or --effort, Claude Code runs at the cap and tells you so.
Worked example
The same prompt run three times on one model, at low, the default, and max: play each level and watch how much work goes into the same result. The prompt asks for a small CSV-to-JSON script tested on a sample file, boring on purpose so the effort levels have room to differ.
Try it in your own environment
Three separate sessions. Do the same four steps in each one. You assemble the comparison yourself, because /usage reports only the session you are in. Check it at the end of each run, write down the token count it reports for the session, then exit and start the next run fresh.
1. Launch a fresh session in its own empty folder, at that run's level
# from an empty folder outside any repo
# run 1 · low
mkdir effort-low && cd effort-low && claude --effort low
# run 2 · default
cd .. && mkdir effort-default && cd effort-default && claude
# then run /effort auto
# run 3 · max
cd .. && mkdir effort-max && cd effort-max && claude --effort maxThe flag (or /effort auto) makes each run start at its own level, because low through xhigh persist into your next session once set with /effort.
2. Paste the same prompt
Write a script that converts a CSV file to JSON. Save it as csv_to_json.py in this folder. Test it on this CSV, saved as sample.csv:
name,team,start_date
Priya,Payments,2024-03-18
Marcus,Platform,2023-11-02
Lena,Support,2025-01-273. When Claude hands the work back, check what this session used
/usageLook for the session's token total; the rest of the screen varies by plan.
4. Exit, then go back to step 1 for the next level
/exitThe three token counts should climb from low to max, and all three folders should hold a working converter. Open the three scripts side by side: the difference in how much got built is the difference you paid for.
The habit to keep
Managing effort comes down to one habit: start at the default, watch what comes back, and adjust one level at a time. Keep that loop running and you will know what level a task needs, and be able to explain to a coworker or an admin why.
Learn more
- Choosing a Claude model and effort level in Claude Code(opens in new tab): the concepts behind model choice and effort, from the Claude Code team.
- Model configuration(opens in new tab): the full reference for
/effort, settings, precedence, and organization limits. - Maximizing value from Claude Code(opens in new tab): a recorded webinar on where a session's tokens go, how to pick the right model and effort level, and what CLAUDE.md and MCP servers add to every turn, from the Claude Code team.
- Optimizing for cost and intelligence(opens in new tab): measured results for effort, prompt caching, and model choice, compared on cost per task, from the Claude Platform docs.
- Cost Optimization on the Claude API(opens in new tab): cost levers applied one at a time to a working agent, for Platform builders, from the Claude Cookbook.