Introduction
What Is Claude Cowork?
Claude Cowork brings Claude’s agentic capabilities to Claude.ai and the Claude Desktop app, enabling multi-step knowledge work beyond coding. Rather than responding to individual prompts sequentially, Claude can tackle complex, multi-step tasks and execute them on a user’s behalf. Users delegate work and return to polished deliverables like formatted documents, organized files, synthesized research, and more.
Claude Cowork sits alongside Chat in Claude.ai(opens in new tab), the API, and Claude Code in the Claude product lineup. What distinguishes it for enterprise is the combination of local file access, connectors to the tools your teams already use (e.g. Slack, Google Workspace, M365), a plugin ecosystem with repeatable workflows that organizations can curate and govern, and scheduled tasks that run on a cadence. It is available on all Claude paid plans in the Claude Desktop app for macOS, Windows, and Linux (in beta); on Enterprise plans, web and mobile need an Owner to turn it on, and working with local files and desktop applications requires the desktop app. On Enterprise plans, the unified Claude experience brings Chat and Cowork together. See the Help Center’s setup article for the unified Claude experience(opens in new tab) to check availability and how admins manage it. The unified experience is not yet available to organizations with zero data retention, the HIPAA-ready configuration, or customer-managed encryption keys.
Requirements
- Claude Desktop app: Required for work on local files, desktop applications, or the browser. Available for macOS, Windows, and Linux (Debian and Ubuntu, in beta). Claude Cowork is also available on the web and in the Claude mobile app, subject to your organization’s settings.
- Claude subscription: Claude Cowork is available to paid Claude plans (Pro, Max, Ultra, Team, and Enterprise). Computer use(opens in new tab) is in beta on Team and Enterprise plans and stays off until your organization turns it on. On those plans, it works in chats in the unified Claude experience and in Claude Code, not in tasks started with the “Cowork” option. Some compliance settings(opens in new tab) rule it out. See plans and pricing(opens in new tab).
- Active internet connection: Required throughout the session.
- Connectors: Claude Cowork is most powerful when you connect it to your favorite apps, services, and data sources via connectors.
Phase 1: Technical Setup
You’re building the delegation infrastructure: identity controls gate who can delegate work to Claude, connectors give Claude the tools to do that work, and observability lets you see what’s happening. Complete these steps to deploy Claude Cowork to your organization.
Planning & Prerequisites
Complete these before touching any admin console. Security review can run in parallel with the other steps.
Assemble your rollout team
Identify who you need before you start. Later steps stall if these people aren’t looped in early.
- Primary Owner (one per org; confirm who holds it)
- DNS admin and IdP admin (already done if on Claude Enterprise)
- Connector owners — one per data source (M365, Slack, Google Workspace)
- MDM admin, if deploying centrally
- Internal champions — identify 2–3 per department as part of your pilot group. These are the people who will drive peer adoption in Phase 2.
Plan desktop app installation
- Claude Cowork is available in the Claude Desktop app. On Enterprise plans it is also available on the web and mobile once an Owner turns on Cowork in the cloud (off by default). That setting covers users on a built-in role. Users on a custom role also need the Cowork in the cloud capability. The unified Claude experience(opens in new tab) also brings it to the web, desktop, and mobile, and doesn’t need Cowork in the cloud. On the Claude Desktop app, decide whether you’ll push via MDM or have users self-install, and plan comms so users know to install it before launch day. See the Claude Desktop collection for installation resources. See Installing Claude Desktop(opens in new tab).
Choose your org architecture
- Decide between a single org with role-based access controls (RBAC) and groups, parent-child, or multiple parents based on how many identity providers you have and how much data isolation you need. This decision shapes every step below and is challenging to change later.
Confirm endpoint and network prerequisites
- When members use Cowork as a separate option on Enterprise plans, it runs locally by default on each user’s machine, with code execution sandboxed in a kernel-isolated environment. As a result, it has different infrastructure requirements than claude.ai. On the web and mobile, Claude Cowork sessions run in Anthropic’s cloud. In the unified Claude experience, work that needs to run code or use files runs in Anthropic’s cloud. For an overview of where Claude Cowork runs, see Use Claude Cowork on Team and Enterprise plans(opens in new tab).
Verify your fleet and network can support it — endpoint and network issues are the most common cause of deployment problems. Ensure that required domains are allowlisted, minimum OS versions are met, and any proxy or firewall rules permit Claude Cowork traffic.
Plan billing and seats
- Confirm that your seat allocation(opens in new tab) covers everyone you intend to provision via SCIM. Even on consumption-based billing, seat count gates provisioning — if SCIM tries to provision more users than you have seats, provisioning silently fails with no error.
Start your security review
- Assemble your review packet from the Anthropic Trust Center(opens in new tab) and the Use Claude Cowork safely(opens in new tab) article. This can run in parallel with the rest of Phase 1. Audit logs record the events listed in Access audit logs(opens in new tab), and Claude Cowork activity isn’t among them; use the Compliance API for Cowork session transcripts.
Identity & Access
SSO before RBAC. Do not enforce SSO or migrate users to custom roles until both are fully configured.
Set up identity and SSO
Identity is the foundation everything else depends on. RBAC, connectors, and deployment all reference the groups you create here.
- For existing Claude Enterprise orgs, confirm your SSO and SCIM configuration and set up IdP groups for role-based access controls . For new orgs, complete the full identity setup(opens in new tab).
- Create IdP groups before configuring RBAC — RBAC references groups, not individual users. Nested IdP groups are not supported; only direct members sync.
- SSO controls who can log in; RBAC (next step) controls which Claude product surfaces they can access — including Claude Cowork.
- Only enforce SSO after both groups/mappings and RBAC roles are fully configured and tested. Enforcing early locks out everyone who isn’t yet provisioned, and those users can’t get back in on their own. An Owner who can still sign in can usually turn off Require SSO for Claude. Otherwise, contact Support.
Configure Role-based access controls
- Create custom roles(opens in new tab) with the Claude Cowork capability and assign them to groups. Users on a built-in role get Claude Cowork whenever it’s on org-wide. If it’s off, leave it off until users are migrated to custom roles. Turning Claude Cowork off doesn't turn off the unified Claude experience, which has its own switch,
Chat and Cowork unified. With Cowork off, Claude can still run code and work with files from a chat if three settings are on:Chat and Cowork unified,Chat, andCloud code execution and file creation. See the Help Center's Enterprise setup guide(opens in new tab). See RBAC setup(opens in new tab) for configuration steps. - Roles are additive — a user in multiple groups gets the union of permissions. Spend limits(opens in new tab) work differently: when a user is in more than one group with a limit, one org-wide setting (Member limit from groups, under Spending defaults in Organization settings > Usage) decides whether the higher or the lower group limit applies.
- Migrate users to custom roles only once roles are configured and every user you migrate is in a group that has one. Users migrated without a role lose access to every feature custom roles control until they get one or you switch them back to their previous role.
Connectors & Hardening
Configure after RBAC is in place so access controls are set before connectors go live.
Set up connectors
-
Connectors let Claude Cowork reach into the tools your teams already use — Slack, Google Workspace, M365, and more — so Claude can read, search, and act on real work data.
-
Connectors use a three-gate model: an admin enables the connector org-wide, the user’s role includes it, and each user links their own account, unless you set up managed authorization through your identity provider. Custom roles control connectors per group. Roles that were already in place were set to “Always allow” on every connector, so nothing changes until you narrow a role; check each role’s Connectors tab. A role you create now starts at “Needs approval” (members confirm each call). Users on a built-in role see every connector enabled org-wide, subject to your organization’s tool policies for each connector. Configure connectors in the admin console under your organization’s connector settings.
-
Prioritize enabling the connectors that map to where your users already do their work. Users who can connect to their everyday tools from day one generate fewer support requests and onboard faster.
Set Up Plugins
- Plugins are how you curate the Claude Cowork experience for your organization. A seeded marketplace gives users high-value workflows from day one instead of starting from scratch.
- Seed your private plugin marketplace if applicable. Configure distribution policies and pre-approve plugins before launch. See Manage Claude Cowork plugins for your organization(opens in new tab).
Configure security controls
- Harden your deployment by configuring network egress allowlists, mount controls, and desktop extension allowlists. Network egress allowlists are configured in the admin console under your organization’s Capabilities settings, desktop extension allowlists under its Connectors settings, and mount controls through your MDM tool.
Deployment & Launch
Deploy Claude Cowork after identity, access, and connectors are all confirmed working.
Deploy the desktop app
- Push the installer via your MDM tool or allow users to self-install. Use the MSIX installer on Windows (not .exe). See Deploy for macOS(opens in new tab), Deploy for Windows(opens in new tab), and Enterprise configuration(opens in new tab) for managed settings.
- After deployment, verify: the VM image downloads, the app launches, and the user authenticates via SSO.
Wire observability
- Set up your OTEL endpoint to export Claude Cowork session data to your SIEM or observability platform. OTEL provides real-time, event-level telemetry for Claude Cowork sessions. Test in a sandbox first if you’re running parent-child. See Claude Cowork monitoring & observability(opens in new tab).
Pre-launch checklist
Before opening Claude Cowork to your pilot group, confirm:
- One user has completed a real task end-to-end
- OTEL dashboards are live and receiving data
- Plugin marketplace is seeded with at least the Anthropic plugins relevant to your pilot teams (if applicable)
- Support channel is live and escalation paths are documented
Phase 2: Change Management & Launch
Claude Cowork introduces a fundamentally different way of working with Claude. In a chat, users collaborate — prompting back and forth to work toward an answer together. In Claude Cowork, users delegate — they describe a task, provide context and tools, define what good looks like, and come back to finished work.
An ideal Claude Cowork task produces a deliverable: a document, a financial model, a research memo, a formatted report. A successful task means the user got the output they expected, in the form they needed. This is the shift your enablement program needs to drive: from chatting to creating.
Companion guide: Each phase below gives you the framework — what to think about and why it matters. For the operational detail of how to scale Claude Cowork workflow across your team, see Scaling workflows with Claude Cowork at your organization(opens in new tab).
Claude Cowork Analytics
Before defining success metrics, know where your data lives. Claude Cowork usage data is available through two channels: the admin dashboard in claude.ai and the Analytics API. Together, they give you visibility into how your organization is adopting and using Claude Cowork — from high-level active user trends down to which skills and connectors see the most use. Where members have the unified Claude experience, both channels report their chat and Cowork usage under Chat and Cowork unified instead of Chat or Cowork. When you add up Claude Cowork spend, tokens, or messages, include it, or your Cowork numbers will seem to drop as members move over. To count people, use the overall active users figure rather than adding products together. The dashboard’s Top connectors and Top skills cards don’t include it.
Admin Dashboard
The admin dashboard (claude.ai org analytics) shows Claude Cowork alongside Chat and Claude Code, from active users to Cowork sessions, and its data refreshes daily (yesterday’s data is available today).
See View usage analytics for Team and Enterprise plans(opens in new tab) for more details.
Analytics API
The Analytics API (Enterprise plan only) provides programmatic access to Claude Cowork usage data, aggregated per day. Claude Cowork adds the following metrics:
- Per-user daily activity: Distinct sessions started, tool actions completed, dispatch turns (autonomous background work — Claude Cowork-exclusive), messages sent, skill invocations (total and distinct), and connector invocations (total and distinct).
- Org-wide summaries: Claude Cowork DAU, WAU, and MAU counts alongside existing Chat and Claude Code figures, so you can compare adoption across products.
- Skill and connector rankings: Each entry now shows how many Claude Cowork sessions invoked it, so you can see which tools your Claude Cowork users actually reach for.
For the full endpoint specification, query parameters, and response schemas, see the Claude Enterprise Analytics API reference(opens in new tab).
Define Success Metrics
The metrics that prove your rollout is working answer three questions — and the answers should improve week over week.
- Are people using it?: You’re looking for the gap between “has access” and “has delegated a task.”
- How deeply?: You’re looking for whether users are actually completing work or just chatting.
Is it paying off?: You’re looking beyond “time saved,” and whether Cowork is being used for work that matters
| 1. Are people using it? | 2. How deeply? | 3. Is it paying off? |
|---|---|---|
| Activation rate (logged in / licensed) | Sessions per active user | Hours re-allocated per week (self-reported) |
| Weekly actives by cohort | Advanced-feature uptake (connectors, skills, plugins) | Named wins per cohort |
| Return rate (week-2 retention) | Champion-to-user touchpoints | Workflows now running on Claude |
| Days from training to first real task | Help-session participation | Cost-to-value comparison |
Value is the hardest column to fill because the easiest metric to reach for — time saved — misses the biggest source of impact: work that wasn’t happening before. Anchor value measurement on three questions:
- What new work is getting done that wasn’t feasible before?
- What business outcome is tied to the new work?
- Where time is being reclaimed, what’s it going toward?
Run period user surveys anchored to specific workflows.
If any column is underperforming, look left first. Low value almost always traces back to an engagement or adoption problem upstream.
Identify & Enable Champions
Champions are enthusiastic adopters who can help drive peer adoption across their teams. Identify internal champions in each department as part of your pilot group and equip them early so they can support their teams from day one. Look for people already experimenting with AI tools or who volunteered for the pilot.
- Select 2–3 champions per department or team
- Give champions early access so they build fluency before launch.
- Equip champions with key talking points on the differences between Claude Cowork and Chat, who to contact for help, and how to report issues.
- Create a dedicated communication channel for champions to share wins, tips, and common questions,
- Recognize and reward champion contributions
Launch Communications
Stage your communications so users know what’s coming, why it matters, and where to go for help. Claude Cowork works with your files, tools, and browser and hands back finished work — it’s a different experience from asking Claude questions, and your messaging should set that expectation.
Every message should reinforce the delegation model: Claude Cowork produces deliverables, not just answers. Users describe a task, provide context and tools, define what good looks like, and come back to finished work.
Pre-launch (2 weeks before)
- Send a message from leadership explaining what Claude Cowork is, why the org is adopting it, and what users can expect. Emphasize that Claude Cowork is for delegating real work — not just chat.
- Share the training schedule and point users to self-service resources. Let them know who their department champion is.
Launch day
- Send the onboarding guide with install instructions (or confirm the app is already pushed via MDM).
- Announce the support channel and office hours schedule.
- Have champions available in their departments to help with first-time setup and answer questions.
Post-launch (week 1)
- Share early usage tips and quick wins. Highlight specific tasks users have successfully delegated — emphasize the deliverable they received, not just that they used Cowork.
- Surface early success stories from champions or pilot users.
- Send a reminder about training resources and the support channel.
Ongoing
- Share regular tips and feature spotlights (e.g., new plugins, scheduled task patterns, Chrome workflows).
- Announce when new connectors are approved and live. Many connectors are not usable until each user links their own account. Share directions to authenticate if the connector requires individual OAuth setup.
- Publish monthly usage updates to leadership using the metrics defined above.
- Run quarterly reviews to assess adoption progress and recalibrate targets.
Phase 3: Enablement & Training
Without enablement, users may treat Claude Cowork as indistinguishable from Chat. Your enablement program needs to build the muscle for delegation — describing a task, providing context and tools, and coming back to finished work.
Structured Training Programs
- All-Staff 101 sessions: 30–60 minute workshops where every attendee completes a real delegation-style task before the session ends. The task should produce a deliverable — not just a chat response. Cover the interface and file access in the context of completing that task, not as standalone steps.
- Department-level enablement: Customized sessions with exec sponsors, focused on workflows relevant to each team. Each session should center on a real task from the team’s actual work — not a demo walkthrough. Equip teams with ready-to-customize workflow templates and the skills and plugins relevant to their function.
- Office hours: Weekly or biweekly drop-in sessions where users bring real work and get hands-on help from champions.
- LMS integration: Package training into trackable courses to monitor completion rates across departments and identify teams that need additional support.
Self-Service Resources
For end users
- Introduction to Claude Cowork(opens in new tab) — self-paced end-user course covering getting started, agents, and plugins.
- Get started with Claude Cowork(opens in new tab) — Set up Claude Cowork, select folders, and complete your first task.
- Use Claude Cowork safely(opens in new tab) — Safety model, guardrails, and responsible use guidance for Claude Cowork.
- Use plugins in Claude Cowork(opens in new tab) — Plugin ecosystem, marketplace, and how to install and use plugins.
For admins
- Use Claude Cowork on team and enterprise plans(opens in new tab) — Enterprise-specific setup, licensing, and admin controls for Claude Cowork.
- Manage plugins for your organization(opens in new tab) — Marketplace setup, distribution policies, and plugin governance for admins.
- Deploying Claude Enterprise with confidence(opens in new tab) — Self-paced course on the five decisions that shape a Claude Enterprise rollout.
General AI literacy
- Claude Academy(opens in new tab) — interactive courses on AI fundamentals and prompt engineering.
- Collaborating with AI(opens in new tab) — broader AI literacy for users new to working with AI.
- Prompt Engineering Guide(opens in new tab) — techniques for getting better results from Claude.
- Help Center(opens in new tab) — comprehensive documentation and FAQs.
Claude Cowork Features to Cover
These are the key capabilities users should understand.
- File access(opens in new tab): Select which folders Claude Cowork can read from and write to. Finished work is delivered directly back to those folders.
- Connectors(opens in new tab): Connect your apps and services so Claude can retrieve data and take actions within them.
- Skills(opens in new tab): Instruction sets that Claude loads dynamically to improve performance on specialized tasks.
- Plugins and marketplace(opens in new tab): Plugin bundles that package skills, connectors, and subagents together. Available through your organization’s private marketplace.
- Scheduled tasks(opens in new tab): Tasks that run on-demand or automatically on a cadence of your choosing.
- Projects(opens in new tab): Group related tasks into workspaces with their own files, context, and memory.
- Claude in Chrome(opens in new tab): Use Claude’s capabilities directly in your browser.
Internal Support Channels
- Create a dedicated communications channel for Claude Cowork questions, tips, and troubleshooting. Champions should be active here daily during the first month.
- Run weekly office hours with champions where users can bring real tasks and get live help.
- Integrate with your IT helpdesk so Claude Cowork issues route to the right team — separate from general claude.ai support if possible. Ensure admins go live with clear escalation paths so users know exactly where to go if something breaks or to request access or more usage.
- Stand up monthly user groups for knowledge sharing — teams that have built useful skills or plugins present to the broader org.
Phase 4: Scaling Adoption
Your pilot validated the approach. Scaling means replicating it — expanding to new teams, demonstrating business impact, and putting governance in place that grows with usage.
Expanding Across Teams
- Prioritize teams whose work regularly produces deliverables — reports, analyses, decks, formatted documents — and who already work in tools with available connectors in claude.ai.
- For each new team: identify 2–3 high-value delegation workflows, appoint a local champion, and deliver tailored onboarding using the department-level enablement sessions from Phase 3.
- Expanding means adding RBAC groups progressively and enabling additional connectors per team’s needs.
Measuring Impact
In Phase 2, you defined metrics across three columns: are people using it?, how deeply?, and is it paying off? At this stage, shift emphasis to the third section. Focus on outcomes that matter to leadership:
- Pair quantitative data with qualitative examples such as short case studies from team leads illustrating real impact.
- Establish a regular reporting cadence (e.g., quarterly business reviews) to keep stakeholders informed.
Governance
As usage grows, your governance needs grow with it. Start with the org-level controls you configured in Phase 1, then refine as you observe what teams build. Today, some governance happens in-product and some requires manual processes outside of Claude Cowork. Plan for both.
What you can govern in-product today
- Connector access: Org-wide on/off, then per group through custom roles. When you enable a new connector, everyone on a built-in role gets it at once, and so does everyone whose custom role allows it — plan your rollout communications accordingly.
- Spend controls: Group-based spend limits, with an org-wide setting for which limit applies across a user’s groups. An org-level cap overrides individual seat limits.
- Plugin marketplace: Curate which plugins appear in your organization’s marketplace. Configure distribution policies, pre-approve plugins, and use group-level overrides to control availability per team. Works with SCIM groups.
- Skill and plugin publishing: Org-level setting with three values (to find it, search Organization settings for “Publishing”). “Off”: users can’t submit skills or plugins to your organization’s library, though owners can still add them directly. “Requires review”: an owner, or anyone whose role has Libraries set to “Can manage”, approves each submission under Requests before it’s published. “Open”: submissions can publish without review. On Enterprise plans, if no one has chosen a setting, a default applies, and it isn’t the same for every organization, so check what yours is set to.
- Skill and plugin sharing: Skill sharing and Share with groups (off by default) are org-level switches on the same page as Publishing, and custom roles, where you use them, decide who can share.
- RBAC: Control who can access Claude Cowork, Claude Code, and other product surfaces via custom roles assigned to groups. Custom roles apply only to users whose role is set to Custom.
Ongoing governance practices
- Maintain an allowlist of approved connectors, routing new requests through your standard change management process.
- Run quarterly curation reviews to archive stale skills and promote high-value workflows to official plugins. Champions can drive this process.
- Review data policies and audit cadences at each stage of rollout as the user base expands.
Capability Governance
Go live with the full platform
Claude Cowork’s value comes from capabilities working together — file access, connectors, skills, and code execution combine to produce finished work. As you scale, evaluate these additional capabilities as governance decisions, not just feature toggles:
- Memory: Enables Claude Cowork to retain context across sessions. Evaluate what level of persistent context fits your data policies.
- Network egress: Controls what Claude Cowork can reach when running code. Your network and data policies should drive this.
- Web search: Lets Claude search the web in Chat and Claude Cowork. Network egress doesn’t govern it: Owners switch it on or off in Organization settings > Capabilities, and users on a custom role also need a role that grants it.
- Office agents (Claude across apps): Lets Claude work across applications. Consider whether your teams’ workflows cross application boundaries.
Building a Lasting Program
Scaling Claude Cowork isn’t a launch, it’s an ongoing program. The organizations that see compounding value are the ones that treat adoption as a discipline: continuously surfacing new use cases, curating the best workflows into reusable skills, and connecting what teams learn back into the enablement program.
For the full operational playbook — program ownership models, champion councils, quarterly review cadences, and long-term sustaining frameworks — see Scaling workflows with Claude Cowork at your organization(opens in new tab).