Deployment, Configuration, and Adoption Playbook
This guide walks you through the four phases of a successful Claude Enterprise deployment: Technical Setup, Change Management & Launch, Enablement & Training, and Scaling Adoption. It also covers Claude.ai and Claude Code access controls, configuration options, and seat management.
Phase 1: Technical Setup
Complete these technical configuration steps before launching Claude to your organization.
Authentication & Access
Follow these steps to configure SSO:
Claude Enterprise supports SAML 2.0 and OIDC (OpenID Connect) for single sign-on (SSO). See Setting Up SSO(opens in new tab) for detailed configuration steps.
- Verify your domain: Single sign-on can't be configured until the domain is verified.
- Test SSO: Configure with a small pilot group before broad rollout.
- Enforce SSO: Require SSO for all access once configuration is validated.
User Provisioning Options
Choose your provisioning method based on your organization's needs. See User Provisioning Overview(opens in new tab) for setup instructions.
- SCIM (recommended): System for Cross-domain Identity Management enables automatic sync from your identity provider (IdP). See SCIM Setup Guide(opens in new tab).
- Just-in-Time (JIT): Users are created upon first SSO login. Simple to set up but offers less control over access.
- Manual: Admin-managed invitations via the Admin Console(opens in new tab). Best for small, controlled pilots.
Claiming is separate from verifying, and optional. Decide whether to claim your domain: Turning claiming on moves the personal accounts on your verified domain into your organization. Without it, those accounts stay outside your organization; restricted organization creation still stops new ones, so turn that setting on either way. Claiming needs restricted organization creation, enforced SSO, and SCIM or JIT provisioning, and it cannot be reversed. See Claim and migrate accounts on your domain(opens in new tab).
Security & Compliance
Claude Enterprise includes robust security and compliance features designed for enterprise environments:
Review security details at the Anthropic Trust Center(opens in new tab) and in the Enterprise Plan Overview(opens in new tab).
- Data retention: Conversations are retained per your policy and exportable via the Compliance API(opens in new tab), which also provides activity logging for security monitoring alongside Audit Logs(opens in new tab).
- No model training: Your organization's data is not used to train Claude models by default.
- Role-based access: Primary Owner, Owner, Admin, and User roles set each member's baseline permissions, and on Enterprise plans custom roles assigned to groups control feature access group by group. See Member Roles Guide(opens in new tab).
Pre-Launch Checklist
- Important considerations before setting up Identity Management — Important Considerations(opens in new tab)
- Domain verified, then SSO configured and tested — Setting Up SSO(opens in new tab)
- User provisioning configured — Provisioning Guide(opens in new tab)
- Security review completed with IT and information security teams
- Data retention policies documented
- Compliance API and Audit log access configured — Compliance API(opens in new tab) and Audit Logs(opens in new tab)
- Set up Connectors — Information on Connectors(opens in new tab)
- Admin roles assigned — Member Roles(opens in new tab)
- Claude Code seat configuration completed (see next section)
Claude Code Access & Seat Configuration
Understanding Claude Enterprise Seat Types for Claude Code
Claude Enterprise offers different seat types depending on your pricing model. The following table summarizes the options and their Claude Code access implications:
| Pricing Model | Seat Type | Claude Code Access |
|---|---|---|
| Seat-Based (Legacy) | Standard | No |
| Seat-Based (Legacy) | Premium | Yes |
| Usage-Based | Chat | No |
| Usage-Based | Chat + Code | Yes |
| Usage-Based | Claude Enterprise | Yes |
Admin Steps to Enable Claude Code
Follow these steps to enable Claude Code access for your users:
- Go to Organization settings > Members in your Claude Enterprise admin console.
- For legacy seat-based plans: Assign Premium seats to users who need Claude Code access. Only Owners and Primary Owners can purchase more seats; Admins and above can change a member's seat type.
- For usage-based plans: Make sure each user who needs Claude Code has a seat type that includes it; Use Claude Code with your Team or Enterprise plan(opens in new tab) lists which seats do. Then set spend limits for the organization, for groups, or for individual members; with none set, spend isn't capped. See how spend limits work.(opens in new tab)
User Authentication for Claude Code
Share the following steps with end users to connect Claude Code to their enterprise account:
- Install Claude Code: Run the command below that corresponds to your operating system to install Claude Code.
- macOS / Linux / WSL:
curl -fsSL https://claude.ai/install.sh | bash - Windows (PowerShell):
irm https://claude.ai/install.ps1 | iex
- macOS / Linux / WSL:
- Start Claude Code: Type "claude" in your terminal.
- Select login method: Choose "Claude account with subscription".
- Authenticate via Enterprise SSO with your corporate credentials.
- Your seat subscription will be linked to Claude Code automatically upon successful authentication.
Admin Monitoring for Claude Code
Monitor and manage Claude Code usage across your organization:
- Navigate to Analytics > Claude Code to view usage analytics
- Monitor usage across all surfaces (Claude.ai + Claude Code)
Phase 2: Change Management & Launch
A successful Claude deployment requires thoughtful change management to drive adoption and demonstrate value.
Define Success Metrics
Establish clear metrics to measure the success of your Claude deployment:
| Metric Category | Metric | Target | Measurement Method |
|---|---|---|---|
| Activity | Weekly Active Users | 70% of licensed seats | Admin Dashboard |
| Activity | Messages per User per Week | 25+ messages | Usage Analytics |
| Activity | Feature Adoption (Projects, Artifacts) | 40% of active users | Feature Analytics |
| Impact | Time Saved per User per Week | 3+ hours | User Survey |
| Impact | User Satisfaction Score | 4.0+ / 5.0 | Quarterly Survey |
| Impact | Tasks Augmented by Claude | 5+ per week | User Self-Report |
Identify & Enable Champions
Champions are enthusiastic early adopters who can help drive adoption across their teams:
- Select 2–3 champions per department or team
- Provide champions with early access and advanced training
- Equip champions with talking points and demo guidance
- Create a champions Slack channel or Teams group for peer support
- Recognize and reward champion contributions to adoption
Launch Communications
Plan a multi-channel communication strategy for your launch:
- Pre-Launch (2 weeks before): Communications highlighting benefits and use cases
- Launch Day: Executive announcement, getting started guide, training schedule
- Post-Launch (Week 1): Tips and tricks, success stories from pilot users
- Ongoing: Weekly tips, monthly newsletters, quarterly business reviews
Phase 3: Enablement & Training
Provide comprehensive training resources to help users get the most from Claude.
Structured Training Programs
Deploying Claude is a technical milestone, but adoption depends on whether people know how to use it effectively. A structured training program ensures users move past initial curiosity into productive, habitual use — and reduces the support burden on your IT and champion teams.
- All-Staff 101 Sessions: Workshops (30–60 min) covering the basics — navigating the interface, writing effective prompts, and using core features like Projects and Artifacts. Run at launch and repeat for new hire cohorts.
- Department-Level Enablement: Targeted sessions built around each team's actual workflows, with an executive sponsor to signal leadership support. Partner with team leads to identify high-value use cases and provide ready-to-use prompt templates. Schedule a follow-up 2–4 weeks later to address questions from real usage.
- Office Hours: Weekly or biweekly drop-in sessions where users bring real work and get hands-on help from champions. Especially valuable in the first 30–60 days.
- LMS Integration: If your organization uses an LMS, package Claude training into trackable courses to monitor enablement coverage and tie completion to access or feature rollout milestones.
Self-Service Learning Resources
Direct users to these Anthropic-provided learning resources:
- Claude Academy(opens in new tab) — Interactive courses covering Claude fundamentals, prompt engineering, and advanced features
- Use Case Library(opens in new tab) — Curated examples of Claude applications across different business functions
- Help Center(opens in new tab) — Comprehensive documentation and FAQs on Claude Enterprise
- Docs Site(opens in new tab) — Comprehensive support for Claude Code and API use
Feature-Specific Guides
Ensure users understand key enterprise features:
Projects(opens in new tab): Organize conversations by topic, client, or workflow. Projects maintain context across conversations and can be shared with team members.
Artifacts(opens in new tab): Create and iterate on documents, code, analyses, and visualizations within conversations. Artifacts can be exported and shared.
Skills(opens in new tab): Skills are folders of instructions, scripts, and resources that Claude loads dynamically to improve performance on specialized tasks.
Enterprise Search(opens in new tab): Connect internal knowledge bases and documents to Claude for organization-specific answers. Supports various file formats and integrations.
Claude Code Training Resources
Provide these resources to help users get started with Claude Code:
- Quick Start Guide(opens in new tab)
- Claude Code Walkthrough(opens in new tab)
- Mastering Claude Code in 30 minutes(opens in new tab)
- Claude Code — DeepLearning.ai Short Course(opens in new tab)
- Claude Code Best Practices(opens in new tab)
- Building and Prototyping with Claude Code(opens in new tab)
Internal Support Channels
Establish ongoing support infrastructure for your Claude users:
- Dedicated Slack/Teams channel for Claude questions and tips
- Weekly office hours with champions or power users
- IT helpdesk integration for access and technical issues
- Monthly user group meetings to share best practices
- Dedicated Claude Code support channel for developer-specific questions
Phase 4: Scaling Adoption
After initial deployment, focus on expanding usage, building internal ownership, and demonstrating sustained value across the organization.
Expanding Across Teams
Prioritize teams with strong use case fit and willing champions. For each new team:
- Conduct a brief needs assessment to identify high-value workflows
- Provision seats (including Claude Code for developer teams) and deliver tailored onboarding
- Appoint a local champion to drive adoption and share early wins across the organization
Measuring Impact
Shift from tracking activity metrics to demonstrating business value. Focus on outcomes that matter to leadership:
- Track adoption (active users, department penetration, feature usage) via the Admin dashboards and API
- Measure productivity gains (hours saved, tasks augmented) through periodic user surveys
- Pair quantitative data with qualitative examples – short case studies from team leads illustrating real impact
- Establish a regular reporting cadence (e.g., quarterly business reviews) to keep stakeholders informed
Feature Rollout & Governance
Introduce advanced capabilities gradually so teams can build confidence without feeling overwhelmed. A natural progression might move from core features (Projects, Artifacts, Connectors) to intelligence features (Enterprise Search, Research) to integrations (Claude Code, Skills) and finally to automation (scheduled tasks, custom connectors).
As usage grows, revisit your governance posture:
- Review data retention policies, audit log cadences, and project visibility defaults
- Maintain an allowlist of approved connectors and extensions, routing new requests through your standard IT governance process
- Configure usage guardrails to manage consumption as the user base expands
Sustaining Momentum
Long-term success depends on building internal ownership and feedback loops:
- Designate a program owner and consider forming a lightweight Center of Excellence to curate prompts, Skills, and playbooks
- Run periodic user surveys, champion roundtables, and usage analytics reviews to surface what's working and what needs attention
- Refresh training materials quarterly to reflect new features and lessons learned
- Incorporate Claude onboarding into your standard new hire orientation
- At each phase of rollout, consider a brief retrospective:
- What use cases emerged?
- What barriers remain?
- What should change for the next phase?
Appendix: Resource Directory
A comprehensive directory of support, training, and enablement resources for Claude Enterprise administrators and end users.
Getting Started
Essential resources for new deployments and first-time users:
- Getting started with Claude(opens in new tab) — First steps, basic navigation, and starting your first conversation
- What are some things I can use Claude for?(opens in new tab) — Common use cases including writing, analysis, coding, research, and creative tasks
- What is the Enterprise plan?(opens in new tab) — Enterprise features including SSO, SCIM, audit logs, custom retention, and dedicated support
- Release Notes(opens in new tab) — Chronological log of new features, improvements, and changes across all Claude products
- How to get support(opens in new tab) — Contacting Anthropic support, submitting tickets, and self-service resources
Training & Enablement
Resources to upskill your organization on Claude:
- Claude Academy(opens in new tab) — Self-paced courses on prompt engineering, Claude features, and best practices
- Prompt Engineering Guide(opens in new tab) — Comprehensive documentation on advanced prompt engineering techniques
- Introduction to Prompt Design(opens in new tab) — Foundational prompt engineering principles
- Claude Enterprise Help Center(opens in new tab) — Central hub for all Claude help articles and documentation
- Use Case Library(opens in new tab) — Real-world examples of how organizations use Claude
Identity & Access Management
- Identity Management(opens in new tab) — SSO setup (SAML 2.0 / OIDC), JIT and SCIM provisioning, and IdP migration
- Restrict access with IP allowlisting(opens in new tab) — Network-level access control by restricting Claude to approved IP ranges
- Enforce Tenant Restrictions(opens in new tab) — Prevent users from accessing unauthorized Claude organizations from your network
- Configuring session security settings(opens in new tab) — Session timeout, re-authentication, and session management policies
User & Seat Management
- Managing members on Team and Enterprise plans(opens in new tab) — Inviting, removing, and managing user roles from the admin console
- Roles and Permissions(opens in new tab) — Primary Owner, Owner, Admin, and User permission levels
- Purchasing and managing seats(opens in new tab) — Seat allocation, scaling, and license management
- Find and join your organization(opens in new tab) — How end users discover and join their company's Claude organization
- Migrating individual accounts to Enterprise(opens in new tab) — Migration paths and data handling when transitioning plan types
- What happens to a user's data when removed?(opens in new tab) — Data retention and cleanup policies when removing users
Governance & Compliance
- Exporting organization data(opens in new tab) — Bulk data export for compliance, migration, or backup
- Usage analytics(opens in new tab) — Dashboard for tracking adoption, usage patterns, and seat utilization
- Audit logs(opens in new tab) — Track user activity, conversation events, and admin changes
- Custom Data Retention Controls(opens in new tab) — Configure retention windows from 30 days to indefinite
- Compliance API(opens in new tab) — Programmatic access for DLP, eDiscovery, and regulatory needs
- HIPAA-ready Enterprise plans(opens in new tab) — HIPAA compliance capabilities, BAA availability, and healthcare configuration
- Business Associate Agreements (BAA)(opens in new tab) — How to request and execute a BAA with Anthropic
- Security & Compliance Overview (Trust Center)(opens in new tab) — Certifications (SOC 2 Type II, CSA STAR), pen test reports, and compliance documentation
Billing & Usage
- Enterprise billing(opens in new tab) — Billing structure, invoicing, and payment options
- Usage credits(opens in new tab) — Buying and tracking usage credits, and reviewing members' requests for more
- Usage limits and best practices(opens in new tab) — Tips for staying within limits and optimizing conversation efficiency
Admin Controls
- Project visibility and sharing(opens in new tab) — Admin controls for project sharing policies
- Control project sharing for your organization(opens in new tab) — Turn off project sharing or public projects, for the whole organization or by role
- Managing user feedback settings(opens in new tab) — Configure whether user feedback is shared with Anthropic
- Cowork for Enterprise(opens in new tab) — Enabling and configuring Cowork mode for your organization
- Visual and interactive content controls(opens in new tab) — Admin controls for visual content generation features
Projects & Knowledge Management
- What are projects?(opens in new tab) — Persistent workspaces for grouping conversations, uploading reference files, and setting custom instructions
- How can I create and manage projects?(opens in new tab) — Creating projects and organizing them across different roles and workflows
- RAG for projects(opens in new tab) — How Claude searches uploaded project files for grounded, accurate responses
- Chat search and memory(opens in new tab) — Search past conversations and let Claude remember key details across sessions
Content Creation & Artifacts
- What are artifacts?(opens in new tab) — What artifacts are, the kinds Claude makes, and how to edit and share them
- Artifacts admin guide for Team and Enterprise plans(opens in new tab) — Which templates members can use, who can share outside the organization, and where to change each setting
- Create and edit files with Claude(opens in new tab) — Generate Word docs, spreadsheets, presentations, and other file types
- Visual and interactive content(opens in new tab) — Charts, diagrams, interactive web apps, and visual outputs
- Uploading files to Claude(opens in new tab) — Supported file types, size limits, and best practices
Research & Reasoning
- Using Research(opens in new tab) — Deep research mode that searches the web and synthesizes findings into comprehensive reports
- Web search(opens in new tab) — Real-time web search to supplement Claude's knowledge with current information
- Extended thinking(opens in new tab) — Step-by-step reasoning for complex problems
- When to use search vs. thinking vs. Research(opens in new tab) — Decision guide for choosing the right tool
Skills & Customization
- What are Skills?(opens in new tab) — Reusable instruction sets that teach Claude specialized workflows and domain expertise
- How to create custom Skills(opens in new tab) — Build skills through natural conversation or manual configuration
- Provisioning Skills for your organization(opens in new tab) — Deploy skills across teams and manage the organizational skills catalog
Cowork & Desktop Agent
- Getting started with Cowork(opens in new tab) — Desktop agent mode where Claude creates files, runs code, and automates workflows
- Using Cowork safely(opens in new tab) — Safety guidelines and sandboxing details
Personalization
- Personalization features(opens in new tab) — Memory, preferred name, and options that shape Claude's responses
- Custom styles(opens in new tab) — Create and apply response styles (concise, detailed, formal, casual, etc.)
- Language preferences(opens in new tab) — Multilingual support and language settings
Enterprise Search & Data
- Using Enterprise Search(opens in new tab) — Search across connected organizational data sources within Claude
Integration Overview
- When to use desktop vs. web connectors(opens in new tab) — Comparison of web-based (Remote MCP) and desktop connector architectures
- Interactive Connectors(opens in new tab) — Connectors that let Claude take actions (not just read data) in external tools
- Claude Tag(opens in new tab) — Use Claude Tag to bring Claude into Slack
Pre-Built Connectors
Ready-to-use integrations with popular enterprise tools:
- Google Drive(opens in new tab) — Access, search, and reference Google Drive files in conversations
- GitHub(opens in new tab) — Browse repos, review PRs, search code, and manage issues
- Microsoft 365(opens in new tab) — Connect Outlook, OneDrive, Teams, and other M365 services
- Microsoft 365 Security Guide(opens in new tab) — Data handling, permissions, and security architecture for the M365 connector
- All pre-built web connectors(opens in new tab) — Full list of available pre-built connectors using Remote MCP
Custom Connectors
Build your own connectors for proprietary or specialized tools:
- Building custom connectors(opens in new tab) — Technical guide for developing and deploying Remote MCP server connectors
- Building desktop extensions with MCPB(opens in new tab) — MCPB tooling for installable desktop extensions
Desktop & Browser
- Claude Desktop(opens in new tab) — Installation, enterprise deployment (Windows/macOS via MDM), managed configuration, and extension allowlists
- Claude in Chrome(opens in new tab) — Browser extension setup, permissions, admin controls, safety best practices, and troubleshooting
Mobile
- Claude Mobile Apps(opens in new tab) — iOS and Android installation, voice mode, dictation, widgets, and shortcuts
Productivity Suites
- Claude in Excel(opens in new tab) — AI-powered formulas, data analysis, and chart creation within Excel
- Claude in PowerPoint(opens in new tab) — Generate and edit slide decks directly inside PowerPoint
Developer Tools
- Claude in Xcode(opens in new tab) — Code completion, debugging, and refactoring in Apple's Xcode IDE
- Claude in Microsoft Foundry(opens in new tab) — Access Claude models through Microsoft Foundry
Claude Code Setup & Configuration
- Claude Code(opens in new tab) — Team/Enterprise setup, model configuration, security reviews, and usage analytics
- Using Claude Code with Team or Enterprise Plan(opens in new tab) — Configuration and deployment for organizational plans
- Claude Code Usage Analytics(opens in new tab) — Track adoption and usage across your organization
- Claude Code Troubleshooting(opens in new tab) — Common issues, fixes, and debugging steps
Claude Code Training
- Claude Academy — Claude Code in Action(opens in new tab) — Self-paced course on Claude Code workflows
Function-Specific Guides
Share these guides with team leads to accelerate adoption in their departments:
- Claude for Engineering Teams(opens in new tab) — Code review, debugging, architecture, and technical workflows
- Claude for Marketing Teams(opens in new tab) — Content creation, campaign analysis, and brand voice
- Claude for Sales Teams(opens in new tab) — Outreach drafting, research, and pipeline management
- Claude for Product Management(opens in new tab) — PRDs, competitive analysis, and user research synthesis
- Claude for Human Resources(opens in new tab) — Policy drafting, interview prep, and employee communications
Industry Solutions
Specialized resources and connectors for regulated and vertical industries:
- Claude for Financial Services(opens in new tab) — Getting started, workflows, prompting strategies, skills, and market data connectors (FactSet, S&P Global, Moody's, Morningstar, PitchBook, LSEG, Aiera, Daloopa)
- Claude for Life Sciences(opens in new tab) — Getting started plus connectors for BioRender, PubMed, Benchling, Synapse.org, 10x Genomics, and Scholar Gateway
- Claude for Education(opens in new tab) — Admin deployment guide, Canvas LTI integration, FERPA-compliant data controls, and end-user FAQs
- Claude for Nonprofits(opens in new tab) — Getting started plus connectors for Benevity, Blackbaud, and Candid
Privacy & Data Handling
- Privacy practices(opens in new tab) — How Anthropic handles user data, model training, and privacy controls
- Who can view my conversations?(opens in new tab) — Data visibility, access controls, and conversation privacy by plan type
- Data ownership for teams(opens in new tab) — Data ownership policies for organizational plans
- Data Processor vs. Controller(opens in new tab) — GDPR role clarification for Anthropic's data handling
- Data deletion for Enterprise(opens in new tab) — Data deletion requests and processes for organizational plans
- Data Processing Addendum (DPA)(opens in new tab) — Where to view the DPA, which is automatically incorporated into the Commercial Terms of Service
- Safeguards(opens in new tab) — Usage policy, safeguard appeals, agent guidelines, content reporting, and vulnerability reporting
Troubleshooting
Common issues and resolution guides:
- Understanding error messages(opens in new tab) — Decode common error messages and their solutions
- Incorrect or misleading responses(opens in new tab) — Understanding hallucinations and how to get more accurate answers
- Content filtering errors(opens in new tab) — Why outputs may be blocked and how to adjust your approach
Video Tutorials
Share these video walkthroughs with your team for visual, hands-on learning.
Getting Started Videos
- Getting started with Claude.ai(opens in new tab) — Interface walkthrough, first conversation, and key features
- Intro to Artifacts(opens in new tab) — Creating and using artifacts in conversations
- Intro to Projects(opens in new tab) — Setting up and managing projects
- Intro to Connectors(opens in new tab) — Connecting external tools and data sources
- Using Research(opens in new tab) — Demo of deep research capabilities
Feature Deep Dives
- Connect your tools for a smarter AI companion(opens in new tab) — Setting up integrations for enhanced capabilities
- Create and edit files to eliminate busy work(opens in new tab) — Document automation with Claude's file creation features
- Prototype AI apps with artifacts(opens in new tab) — Building functional app prototypes using artifacts
- Teach Claude your way of working using skills(opens in new tab) — Creating and applying skills for consistent outputs
- Create a skill through conversation(opens in new tab) — Building skills via natural conversation
- Claude in Chrome(opens in new tab) — Walkthrough of the Claude in Chrome extension
Integration Tutorials
- Using the GitHub integration(opens in new tab) — GitHub connector setup and usage
- Using the Google Docs integration(opens in new tab) — Working with Google Docs in Claude
Function & Industry Videos
- Claude for Engineering(opens in new tab) — Code review, debugging, architecture, and technical workflows
- Claude for Marketing(opens in new tab) — Content creation, campaign analysis, and brand voice
- Claude for Sales(opens in new tab) — Outreach drafting, research, and pipeline management
- Claude for Product Management(opens in new tab) — PRDs, competitive analysis, and user research synthesis
- Claude for Human Resources(opens in new tab) — Policy drafting, interview prep, and employee communications