Unified Claude brings chat and Claude Cowork together on web, desktop, and mobile. Until now, a member of your Claude Enterprise organization chose between the two before they started working with Claude. With unified Claude they no longer make a choice, and both kinds of work can happen in the same conversation.
Chat is the back-and-forth your members already know: they ask, Claude responds, and they decide what happens next. For example, a member shares the variances they've already worked out and asks Claude to help draft a summary.
Agentic work is where Claude runs code or works with files and returns finished work to review. For example, that member points Claude to the quarter's budget and actuals, and Claude runs the variance analysis and drafts the findings as a one-page memo.
As your organization moves to unified Claude, what Claude can do for your members in a single conversation changes, so your spend may change with it. The usage and spend data available in your Claude Enterprise account can support you as you plan.
This tutorial shows you how to understand and use that data to revisit your spend controls and make the case for your spend to your stakeholders.
By the end, you'll be able to:
- Find the usage and spend data available to you
- Interpret that data to understand how your members work with Claude
- Identify the controls you can use to manage spend
- Run a pilot to test your plan with a small group first
- Make the case for your spend by pairing it with the work it went toward
What you need
- A Claude Enterprise organization on usage-based billing
- The Owner or Primary Owner role, which can change your spend controls and access all analytics. For the Analytics API, only your Primary Owner can turn it on and create the key
- Usage and spend data in your Claude Enterprise account, from how your members have used Claude so far
What you're budgeting for now
Your current spend controls were set when chat and Cowork were separate, and a member started in one or the other. With unified Claude, every conversation starts in the same place and moves into agentic work when the task calls for it.
Pricing stays usage-based, so what you spend depends on how your members use Claude. That means you're budgeting for one mix of chat and agentic work, shaped by the tasks your members bring. Depending on the task, agentic work can use more tokens than a quick chat. Claude Enterprise admins have controls for managing this usage. Now is the time to revisit your controls with that in mind.
What you can see, and what it tells you
Your Claude Enterprise account already holds usage and spend data from how your members work with Claude today. You can use it to set a baseline, so you can track how your spend changes with unified Claude. You can look at this data in Analytics and on the Usage page, or bring it into your own tools.
A good starting point is to look at what could shift after the move. For example, you can look at how much your organization spends on Claude, how that spend is spread across your members, how agentic the work is, what the spend is going toward, and whether anyone is reaching a spend limit. You'll have questions of your own too. Understanding what you can see is what lets you decide where your controls need to change, and where they don't.
Here are your data sources, grouped by where you find them.
In Analytics
- Analytics dashboard(opens in new tab). The dashboard in your Claude Enterprise account, where you can see your organization's usage and spend.
- Spend report(opens in new tab). You can export a CSV of your spend data from the analytics dashboard, for the period you choose, up to 90 days back. Each row is one member's use of one model.
- Smart reports(opens in new tab). Reports Claude writes about how a team uses Claude, from a sample of the team's sessions. Smart reports are off by default. They aren't designed for, and shouldn't be used for, evaluating individual performance or making employment decisions.
- Surveys(opens in new tab). Short questions you create in Analytics, which your members answer inside Claude.
- Analytics chat(opens in new tab). You can ask about the same analytics in plain language and get back a chart and a short summary.
In Organization settings
- Usage page(opens in new tab). A page where you can see your members' spend next to their spend limits.
For your own tools
- Analytics API(opens in new tab). You can use it to bring the same analytics into your own tools as data: activity for each member by day, and, in beta, usage and cost by day, product, model, or group. Only your Primary Owner can turn it on and create the key.
- OpenTelemetry(opens in new tab). You can stream Cowork events into the observability tools you already use. The events include each request's model, token counts, estimated cost, and duration.
| Question | Where to look | What it tells you |
|---|---|---|
| How much are we spending? | Analytics dashboard: total spend and spend by model, for the month, quarter, or year. Spend report: the product, requests, tokens, and spend in each row. | Where you stand today, and which products and models your spend sits in. |
| How is spend spread across our members? | Analytics dashboard: spend concentration. Usage page: month-to-date spend for each member, next to their spend limit status. | Whether spend is even across your organization or carried by a smaller number of members, and who they are. |
| How agentic is the work? | Analytics dashboard: How agentic is their work? (beta), a chart on the Overview page. Analytics API: unified Claude activity for each member, in two parts: chat, and sessions, which cover the cloud sessions where agentic work runs and the Cowork desktop app. OpenTelemetry: the model, token counts, estimated cost, and duration of each request in a Cowork session. | How agentic the work is across your organization. With the Analytics API, you can also see how each member's unified Claude activity splits between chat and sessions, and how that shifts over time. |
| What is the spend going toward? | Smart reports: workstreams and types of output, with spend attached to each at list price. Surveys: what your members use Claude for, and what it's worth to them. | What your spend is going toward, in the shape of the work itself and in your members' own words. |
| Is anyone reaching a spend limit? | Usage page: Blocked by a spend limit (who is blocked right now, who is near their limit, and the member-days lost this month), and time at limit (for all members, and for your top 10% by spend). | Where your limits are working as intended, and where your most engaged members may need more headroom. |
You can ask Analytics chat(opens in new tab) some of these in plain language. You can also bring your data into the tools you already use, with the spend report, the Analytics API, or OpenTelemetry(opens in new tab), and set it beside what you know about your own teams.
After your members move: the unified Claude line
Everything above works with the data you have today, and it keeps working after the move, with a few changes to know about. Once a member has unified Claude, most of their chat and Cowork usage is reported on its own line, Chat and Cowork unified. The Top connectors and Top skills cards don't include that line yet. How usage is counted or billed does not change. Keep this in mind when you compare spend before and after. For more on how unified Claude usage is reported, see Set up and manage the new unified Claude experience for your Enterprise organization(opens in new tab).
Going further: combining sources
You'll have questions of your own that reach across more than one source. One way to think about combining them is to let each answer point you to the next place to look.
Who is reaching a spend limit, and what are they working on?
- Usage page.Which group spends the most time at its limit
- Smart report.Scoped to that group: what they're working on, and the spend attached to it
- Survey.Sent to that group: what the work is worth to them
- What you have.One group's time at limit, the work behind it, and their view of it, side by side
Usage page → smart report → survey → what you have
How did things change for the same members after they moved?
- Analytics API: usage and cost (beta).Spend by day for the same members, before and after
- Analytics API: activity.How much of their unified Claude activity is chat and how much is sessions
- Analytics.How agentic is their work? (beta), for the wider view across products
- What you have.The change in spend next to the change in how they work
Usage and cost → activity → Analytics → what you have
How does a team work with Claude today, before they move?
- Spend report.Their spend, requests, tokens, and models today
- Analytics API: activity.Their conversations, files uploaded, artifacts created, and connector use by day
- Smart report.Run on chat: the kinds of output they produce, and the spend attached to each
- What you have.A starting picture of that team to set later numbers against
Spend report → activity → smart report → what you have
How does one group's unified Claude spend relate to its mix of chat and sessions?
- Analytics API: usage and cost (beta).The group's total on the unified line, by member and day
- Analytics API: activity.The same members and days, split into chat and sessions
- OpenTelemetry.An estimated cost for each request in a cloud session
- What you have.The group's total, how their activity splits, and an estimate for the sessions within it
Usage and cost → activity → OpenTelemetry → what you have
Once you understand where your spend goes and what it's going toward, you're ready to think about how you can manage it.
What you can control
You can manage spend with two kinds of controls: spend limits and model settings. With spend limits, you set how much can be spent, and by whom. With model settings, you shape how many tokens a task uses along the way. You can set spend limits by group, and model settings by custom role(opens in new tab).
Spend limits
Choosing the amount for a spend limit is a trade-off. A lower one keeps spend close to plan and can pause members partway through work they rely on Claude for. A higher one keeps work moving and lets spend build before you've looked at what it's going toward. Usage can go slightly over a limit before it pauses. Use what you saw in your data to choose the amount for each group's spend limit.
| Control | How it affects spend |
|---|---|
| Organization spend limit(opens in new tab) | Sets the cap for what your entire organization can spend. When it's reached, usage stops for everyone until you raise it or the next billing period begins. Alerts go out at 75% and 90%. |
| Group spend limit(opens in new tab) | Gives every member of a group the same monthly limit. It applies to each member separately, not to the group's total. |
| Individual spend limit(opens in new tab) | Sets a monthly limit for one member. It takes precedence over any group limit. |
| Pooled group budget(opens in new tab) | Gives a group one shared monthly amount to draw from, alongside each member's own limit. Usage counts against both, so a member stops when their own limit or every pooled budget they can use runs out. |
| Spend limit increase requests(opens in new tab) | Members are notified as they near their limit and can request more once they reach it. The request comes to you. |
When spend limits overlap, a member's individual spend limit applies first, then their group's. A member with neither, and no seat-type default, has no spend limit of their own, but the organization limit and any pooled budget still apply.
Model settings
With model settings, the choice is who decides which model to use. Some organizations set model choice centrally, and others leave it with members as part of learning to work well with Claude. You can take either approach with your controls.
| Control | How it affects spend |
|---|---|
Default model(opens in new tab) | Sets the model new conversations start on, for your organization or for a custom role. Model choice has a direct effect on spend, and the default shapes what most members run day to day. |
Model access(opens in new tab) | Sets which models are available at all, for your organization or for a custom role. |
| Effort level(opens in new tab) | Higher effort uses more tokens than lower effort. You can set the level new conversations start at, and cap the highest level members can select. |
Efficient mode(opens in new tab) | Keeps unified Claude on Sonnet and Haiku models and starts new sessions at low effort, for your organization or for specific custom roles. Other products aren't affected. |
The controls work together. Spend limits decide where usage pauses. Model settings change how quickly members get there. Spend limit increase requests give members a way to keep going.
Once you know what you can control, you can run a pilot to try a change with a small group of members before you apply it to everyone.
Run a pilot to get your own numbers
You may consider running a pilot before you widen access. By giving a small set of members unified Claude first, you can analyze their usage to extrapolate numbers for your greater organization. Consider monitoring usage and gathering feedback for two weeks before expanding in waves.
Here's what you could get out of a pilot:
- A before and after. The same members' spend before the move, next to their spend after it.
- The work itself. What members start handing to Claude, and what they say about it.
- How your limits fit. Who nears a spend limit, who reaches one, and how requests for more reach you.
- A control in action. What a change to a spend limit or a model setting does before it applies to everyone.
You'll learn the most from a pilot when the pilot group looks like your organization: a mix of functions, and members who have used Cowork alongside members who haven't. Use what you want to learn to decide which sources you'll want in place before it starts.
A pilot is one way to do this. If your whole organization moves together, you have the same data and the same controls, and you read and adjust as you go. For the steps, see the setup article(opens in new tab) and Set up role-based permissions on Enterprise plans(opens in new tab).
Make the case for your spend
Making the case means showing your spend and the work it went toward side by side. A number on its own tends to prompt one question, whether it can be lower. A number paired with the work prompts a more useful one, whether this is the work you want your members relying on Claude for. You can shape the conversation around three questions, whose answers you can find in the resources shared above.
- How much are we spending? Start everyone from the same figure. A trend says more than a total, and a view by team or function says more than an organization-wide average.
- What is it going toward? Tie the spend to the work: the workstreams it supports, the kinds of output it produces, and what members say it changed for them. Smart reports(opens in new tab) cover the first two, and surveys(opens in new tab) cover the third.
- Does this spend make sense for us? This one is yours to answer. You know your organization's priorities, so you're the one who can say which work you want more of. The answer can differ from one team to the next, and it can change as members find new uses.
The order matters. Look at the spend, understand what it's tied to, and then decide. A decision made that way is one you can explain, whether it leads to more room for a team, less, or no change at all.
These aren't questions you answer once. As your members settle into unified Claude, the mix of work may take some time to settle, so it helps to have a specific person or team responsible for reviewing these numbers on a regular basis.
Go deeper
You can now look at your data, adjust your controls where it makes sense, and make the case for what you decide. To go deeper into any of these topics, see the resources below.
The move to unified Claude
- Set up and manage the new unified Claude experience for your Enterprise organization(opens in new tab): turning it on, rollout, how usage is reported, and
Efficient mode - The unified Claude experience: what admins need to know(opens in new tab): an overview of cost, controls, rollout, and data retention
- Unified Claude: end-user rollout kit(opens in new tab): materials for telling your members about the move
- Set up role-based permissions on Enterprise plans(opens in new tab): custom roles that set which features members can access
Seeing your usage and spend
- View usage analytics for Team and Enterprise plans(opens in new tab): the analytics dashboard and the spend report
- How am I billed for my Enterprise plan?(opens in new tab): the Usage page and spend limits
- Get started with smart reports(opens in new tab): how they work, what they show, and how to create one
- Create surveys for your organization(opens in new tab): asking your members short questions and reviewing the answers
- Use analytics chat to ask Claude about usage(opens in new tab): what you can ask, and how to review and export results
Bringing data into your own tools
- Analytics API(opens in new tab): engagement, adoption, and cost data, and how to get access
- Usage and Cost Analytics API(opens in new tab): token usage and cost, by model and other dimensions
- Monitor Claude Cowork activity with OpenTelemetry(opens in new tab): streaming Cowork events into the observability tools you already use
Controlling spend
- Manage groups and group spend limits on Enterprise plans(opens in new tab): creating groups, setting group spend limits, and which spend limit applies
- Manage pooled group budgets on Enterprise plans(opens in new tab): how pooled budgets work, and how to set and monitor them
- Spend Limits API(opens in new tab): individual spend limits and spend limit increase requests
- Set a default model for your organization(opens in new tab): the model and effort level new conversations start on
- Manage model access for your organization(opens in new tab): which models members can use, and capping the effort level