Loading

Six skills for financial service professionals

Introduction to six specialized AI skills for financial professionals including valuation modeling, competitive analysis, research reports, and due diligence.

5 minClaude

Claude for Financial Services Skills are specialized tools designed to help financial services professionals with key workflows. These Skills provide Claude with targeted capabilities for common financial analysis, research, and document creation tasks, helping you work more efficiently and consistently.

These Skills are in research preview and available exclusively to Claude for Financial Services users who sign up on our waitlist. We will periodically review this list and grant interested users access to this feature. If you have an Enterprise plan, you should contact your account manager to receive priority access.

A comps table, a DCF model, and an earnings update each follow a structure your team already expects, and rebuilding that structure takes time that belongs to the analysis itself. These Skills carry the structure so your effort goes to the judgment calls. Decide what a good output looks like before you start: a clear bar for format and content lets you evaluate the result instead of reacting to it. If you’re looking for information about Skills in general, see What are Skills?

Prerequisites

For admins (Enterprise plans): Owners must first turn on both code execution and Skills for the organization. To find the two switches, open Organization settings, search for “Skills” and click the first result. Members won’t see Skills until both are on. The Help Center has more on managing skills for your organization.

For individual members: once Skills are enabled for your organization, you can manage your skills.

How to enable Skills

  1. Make sure Create and edit files (also called Code execution and file creation) is enabled. On Enterprise plans your admin controls this at the organization level (the code execution switch above); individual Free, Pro, Max, and Ultra accounts manage it in Settings. Skills run in Claude’s secure sandboxed computing environment.
  2. Open your skills.
  3. Add or remove skills as you need them. You can also upload your own.

Read more about using Skills in Claude.

Comps analysis with public/private peers

This Skill generates peer benchmarking tables with valuation multiples and operating metrics that auto-refresh with live data.

What it does: Creates comprehensive comparative analysis between a target company and selected peers using both public and private company data.

Suggested data sources:

  • Public company fundamentals (FactSet/CapIQ/Daloopa)
  • Private company fundamentals (PitchBook)
  • M&A transactions data (PitchBook)

Key outputs:

  • Excel spreadsheet with peer company financial data and valuation multiples
  • Written analysis documenting peer selection rationale and key insights

Discounted Cash Flow (DCF) modeling

This Skill builds discounted cash flow models with proper WACC calculations, scenario toggles, and sensitivity tables.

What it does: Constructs comprehensive DCF valuation models with detailed cash flow projections and scenario analysis.

Suggested data sources:

  • Public company fundamentals (FactSet/CapIQ/Daloopa)
  • Consensus estimates (FactSet)
  • Broker research

Key outputs:

  • Excel DCF model with detailed cash flow projections and valuation
  • Sensitivity analysis showing impact of key assumptions
  • Executive summary with valuation range and key drivers

Initiating coverage research

This Skill helps conduct comprehensive company research for initiating coverage, including business model analysis, competitive positioning, and financial performance review.

What it does: Produces thorough research reports with investment recommendations, financial models, and valuation analysis for new coverage initiations.

Suggest data sources:

  • Web search on key company developments
  • SEC filings (EDGAR)
  • Public company fundamentals (FactSet/CapIQ/Daloopa)
  • Earnings transcripts (Aiera)

Key outputs:

  • Comprehensive initiation report with investment recommendation and price target
  • Detailed financial model with projections and valuation analysis
  • Executive summary presentation for investment committee review

Strip profile/business overview creation

This Skill creates concise 1-2 page company summaries for pitch books and buyer lists with key metrics and investment highlights.

What it does: Generates professional company profiles with executive summaries, business overviews, financial summaries, and supporting appendices.

Suggested data sources:

  • Public company fundamentals (FactSet/CapIQ/Daloopa)
  • Private company fundamentals & developments (Pitchbook)

Key outputs:

  • Professional company profile presentation with executive summary
  • Business overview document with key metrics and positioning
  • Investment thesis summary with growth drivers and risks

Due diligence data pack creation

This Skill processes data room documents into structured Excel data packs with financials, customer lists, and contract terms.

What it does: Extracts and organizes key information from CIMs, offering memorandums, and other due diligence materials into standardized formats.

Suggested data sources:

  • Due diligence / CIM documents (SharePoint, Egnyte)

Key outputs:

  • Standardized financial data pack with historical and projected financials
  • Executive summary highlighting key investment metrics
  • Normalized data for comps analysis and modeling

Earnings Analysis

This Skill creates professional equity research earnings update reports analyzing quarterly results for companies already under coverage.

What it does: Creates fast-turnaround earnings analysis focusing on beat/miss analysis, key metrics, updated estimates, and revised thesis. Generates an 8-12 page document (3,000-5,000 words) including summary tables and charts.

Suggested data sources:

  • Earnings call transcripts (Aiera)
  • Investor presentations (Daloopa, Aiera)
  • Public company fundamentals (FactSet/CapIQ/Daloopa)

How to use these Skills

Claude for Financial Services Skills work automatically when relevant to your task. You don’t need to explicitly invoke them—Claude determines when each Skill is needed based on your request.

For example, if you ask Claude to “Create a DCF model for Company XYZ,” Claude will automatically use the DCF modeling Skill. Similarly, asking for “comps analysis for ABC Corp” will trigger the comps analysis Skill.

To guarantee Claude uses the skill, you are also welcome to explicitly instruct Claude to use the skill. For example, append “please use DCF skill” to the prompt.

Practice: run one Skill on a company you know

Pick a company you cover or know well and ask for a comps analysis. Name the skill and spell out the shape of the output, since the spreadsheet has to fit how your team reads it:

Build a comps analysis for [a company you know well] with five public peers. Include valuation multiples and operating metrics for each peer, and a short write-up of the peer selection rationale. Please use the comps analysis skill.

When the spreadsheet comes back, check it the way you would check a first draft from a new analyst. Trace two or three of the multiples back to the underlying fundamentals, and read the peer selection rationale against the set you would have chosen yourself. Expect to adjust the first pass: a peer you would swap out or an assumption you would set differently is normal, because the Skill produces the draft and the judgment stays yours. If something doesn’t tie out, point it out and ask Claude to revise.

Best Practices

  • Be specific about your requirements: Clearly state the company name, analysis type, and any specific parameters you need.
  • Provide context: Share relevant details like industry, time period, or specific metrics you want to focus on.
  • Review and refine: After Claude generates output using a Skill, you can ask for adjustments or additional analysis.
  • Leverage multiple Skills: Many workflows benefit from using several Skills together—for example, using the research Skill to initiate coverage, then the DCF Skill for valuation.

One habit carries beyond these six Skills: whenever a deliverable has to fit an existing workflow, name the skill you want and the format the output needs in the same prompt, then trace the numbers that matter back to their sources before the output leaves your desk.

Learn more about Skills