What you'll have at the end
Your organization has Claude seats. You may be just starting out or mid-rollout. Some may be sitting unused, and some staff may already be using personal AI accounts you can't see. Training and use cases are part of the answer, but the first step is to put in writing how to use AI safely at work and what the guardrails are. This tutorial is that foundation, in three phases.
By the end, you'll have:
- Answered "how is my data used by Claude?" in writing, with links to the public pages your executive director (ED), board or legal counsel can check for themselves.
- Written a one-page AI use policy that leadership has signed and that gives staff clear guardrails around AI use.
- Invited every staff member to your organization's Claude account and told them what the policy allows and what it doesn't. AI use moves off personal accounts and onto the account you govern.
This isn't product training or a settings walk-through: for those see Claude Academy(opens in new tab) and the Claude Enterprise Administrator Guide(opens in new tab), and if you haven't set up your account yet, start with Getting started with Claude for nonprofits(opens in new tab).
This tutorial covers both Enterprise and Team plans. It's written for Team. Where Enterprise differs, an On Enterprise callout says so.
Before you start
Who this is for. You, the admin in charge of your organization's Claude settings, holding the Owner or Primary Owner role (roles below). If Organization settings > Members says you're an Admin, pair up with an Owner. Throughout, "you" means you, the admin, and "staff" means everyone at your organization who uses Claude.
| Role | What they can do |
|---|---|
| Primary Owner | One per organization, usually whoever set up the account. Can do everything an Owner can do, plus an organization-wide data export. |
| Owner | Changes the organization settings in Phase 3. |
| Admin | Invites and removes people. Can't change Phase 3 settings. |
| User | Uses Claude. Sees only their own chats and what colleagues share. |
Who you need. On Team: mostly you. You'll still send three questions to staff in Phase 2, and whoever leads the organization signs the half-page policy at the end.
Setup time. Team: about 30 minutes of your time, and a few days for staff to answer three questions.
Phase 1 - Understand how Claude handles your data
Nonprofits ask us the same six questions about their data. Each is answered below in plain English, with a link to the public page behind it. This summarizes Anthropic's public documentation and isn't legal advice. If anything here differs from your organization's agreement with Anthropic (for most Team plans, the Commercial Terms you accepted at signup), the agreement governs.
Note your organization's answers as you go, as you will use them in Phase 2.
Team vs Enterprise
Default data handling is the same on both plans: no training on your data by default, same default privacy, same security certifications (SOC 2, ISO 27001, ISO 42001). Both plans have single sign-on (SSO), domain verification and just-in-time (JIT) provisioning (accounts created the first time someone signs in).
1. What data goes into Claude?
The data you already have. Claude works with what staff give it: what they type or paste, files they upload(opens in new tab) (spreadsheets, PDFs, documents), and, if you turn connectors(opens in new tab) on, what it can read from tools like Google Drive or Microsoft 365. It can't reach anything you haven't connected, and with connectors on, it pulls in only what's relevant to what someone asks.
In practice that looks like a development director uploading last year's gift spreadsheet and asking which lapsed donors to call first, or a program lead pasting in survey responses to find the themes. Start there: the spreadsheets, documents and notes staff already handle every day.
Most of this information is already covered by rules you have today.
What's new is the conversation history: what staff asked and what Claude answered. The next five questions cover it: whether it's used to train models, who can see it, how long it's kept and where, and what changes when you connect other tools.
2. Is our data used to train Claude?
No. By default, Anthropic does not use conversations (including inputs and outputs), files or connected data from Team or Enterprise accounts to train its models. This is the same on both Team and Enterprise plans. Learn more at our Privacy Center(opens in new tab) and in the Commercial Terms of Service(opens in new tab).
The exception you control: when a staff member clicks thumbs-up or thumbs-down on a response, that conversation is submitted to Anthropic as feedback and may be used to improve Claude (see Manage user feedback settings(opens in new tab)). Owners can turn it on or off, so check how yours is set.
3. Who can see our conversations?
- Colleagues. Other staff see a conversation only if the person who had it shares it with them. Sharing a project(opens in new tab) (a workspace with its own instructions, files and chats) shares its instructions and files, not the chats in it. Each person's chats stay private by default. Owners decide whether projects can be shared or made public (visible to everyone in your organization, not outside it) at all.
- Owners and Admins can't browse conversations in the app either. A few routes do reach content, and you decide who holds them. Both plans: the Primary Owner can run the organization-wide data export(opens in new tab) of all conversations.
- Memory, if you turn it on, is private to each person, though it's included in organization data exports. See memory controls for Team and Enterprise plans(opens in new tab).
- At Anthropic. Anthropic may process data for internal processes such as safety-related review, product support or incident response(opens in new tab). Review the Data Processing Addendum(opens in new tab) for details.
- Outside your organization. People outside your organization can see only artifacts (something Claude built in a chat, like an interactive page or tool), and only if your settings allow it. Owners control outside sharing, by email invitation(opens in new tab) and by link. Email invitations are on by default on Team and off on Enterprise; you'll set both in Phase 3. See Share artifacts(opens in new tab).
4. How long is data kept, and can we delete it?
- Conversations stay in your account until the staff member deletes them (or, on Enterprise, your retention period removes them). Once deleted, they leave that person's history immediately and Anthropic's back-end systems within 30 days, except where the law requires longer retention or as described below.
- Content that automated systems flag under Anthropic's Usage Policy(opens in new tab) (Anthropic's own rules for what Claude may be used for, separate from your policy) can be kept for up to two years, and the classification itself (a score, not your content) for up to seven years. This applies to flagged content, not everyday conversations.
- On Team, there's no auto-delete: conversations stay until staff delete them.
Learn more about how long Anthropic stores your organization's data(opens in new tab).
5. Where does our data live, and who else handles it?
- Data is stored in the United States. By default, processing may route through data centers in the US, Europe, Asia and Australia (Enterprise plans on usage-based billing can restrict inference to the US). See where Anthropic's servers are located(opens in new tab).
- Anthropic uses a published list of sub-processors(opens in new tab): cloud hosting, support, billing and similar vendors. Anthropic posts changes to the Trust Center and gives advance notice of new sub-processors under its Data Processing Addendum(opens in new tab); you can subscribe to the Trust Center news feed.
- Anthropic holds SOC 2 Type II, ISO 27001:2022 and ISO/IEC 42001:2023 (AI management) certifications. Reports and certificates are available from the Trust Center, some on request. See what certifications Anthropic has obtained(opens in new tab).
Review security details at the Anthropic Trust Center(opens in new tab).
6. What happens when we connect Claude to our other systems, or use skills?
Connectors(opens in new tab) (Google Drive, Gmail, Microsoft 365, Slack, your CRM via a custom connector, and others) let Claude read from a system when it's relevant to what a staff member asks, and take actions in it if you allow them.
- In your connected systems, Claude only sees what the user has access to. Take Google Drive: if a staff member can't open a file in Drive, Claude can't open it for them either. Each person signs in to the connected tool with their own account. Two exceptions you'd set up on purpose: a custom connector(opens in new tab) (one your IT team or a vendor builds) that uses one shared login reaches whatever that login can access, and with enterprise-managed authorization(opens in new tab) IT authorizes a connector once for everyone. Making a connector available doesn't hand Claude anyone's login.
- Claude retrieves what's relevant at the time of the request. Whatever it retrieves becomes part of that conversation and follows the same rules as questions 2-5: not used for training by default, visible to other staff only if the conversation is shared and to admins as described in question 3, same retention. The connected service itself still handles your data under its own terms. See how the Google Workspace connectors handle your data(opens in new tab).
- Owners decide which connectors are available at all, what each may do (always allow, needs approval or blocked, per action) and, on Enterprise, which groups get which. Desktop extensions(opens in new tab) in the Claude Desktop app are open by default until you turn on the allowlist. You'll set all of this in Phase 3.
Skills(opens in new tab) are packaged instructions and reference files that teach Claude how your organization does a specific task, such as "draft a grant report in our format." Anything you put in a skill is treated like anything else you give Claude: not used for training by default, visible only where it's shared and to admins as described in question 3. Owners decide who can create, share and publish skills; see provision and manage skills for your organization(opens in new tab).
What this means for donor, client and health data
- Donor and client information: most of it can go into your organization's Claude account within your policy.
- Donor data such as names and giving history: yes, within your policy.
- Client-identifying information such as names and case notes: also within your policy, and the Phase 2 template makes it an ask-first item.
- Health and disability details: leave them out unless your organization has the HIPAA-ready version of Claude (Enterprise plans only); if protected health information (PHI) is central to the work you want help with, read "Covered by HIPAA?" below first.
- Immigration status: handle it like health details.
- In every case, by default none of this is used for training, it's visible only to the staff it's shared with and to admins as described in question 3, and your organization is responsible for complying with the laws that apply to its data (see the Commercial Terms(opens in new tab) and the Data Processing Addendum(opens in new tab)).
- Covered by HIPAA? If you're a clinic or a health plan, or you handle health records for one, protected health information (PHI) needs a Business Associate Agreement (BAA) with Anthropic. That's available with the HIPAA-ready configuration on Enterprise plans(opens in new tab), and not on Team. On Team, keep PHI out of Claude entirely and use it for everything else: grant writing, board reports, policies, de-identified program summaries. If PHI is central to the work you want help with, contact our sales team(opens in new tab) about Enterprise.
- Not sure whether HIPAA applies to you? That depends on the services you provide and who you provide them for. Anthropic can't make that determination for you. Check with your legal counsel or compliance lead before client health details go in.
- When in doubt, ask one question: would I be comfortable if a colleague saw this in a shared project? If not, leave it out or strip the identifying details first. Staff can apply that test without legal training.
Phase 2 - Write your AI use policy
If you don't have a written AI policy yet, that's normal. Write something short first and treat it as a living document. You're not starting from scratch: as Phase 1 said, your existing confidentiality rules still apply, and this policy mostly says how they carry over to Claude.
Don't try to cover every team and every scenario in one pass. Start where the need is clearest (one program team, one type of data, one connector) and add to it as staff bring you new use cases and as Claude changes. Holding out for one comprehensive policy is how organizations stall, and the next product update would reopen it anyway.
Step 1 asks staff before you draft anything, so the policy answers their real questions in their own words.
Step 1. Run a three-question staff check-in (give people 3-4 days to answer)
Before you write anything, find out what's already happening. Leadership and staff usually see AI use differently, and NTEN and The Bridgespan Group's State of Nonprofit AI Adoption and Governance report (2026)(opens in new tab) describes the gap. A short check-in closes most of it and gives you raw material for the policy.
Send the questions below to all staff (Team) or through team leads (Enterprise), as an anonymous form:
We are in the process of putting together an AI use policy, and would like your input so that the policy reflects how you actually work and what you need to be successful. Please take a few minutes to answer these three questions - there are no wrong answers, and all responses are anonymous.
1. What are you already using AI for at work, if anything?
2. What would you want to use it for if you knew it was OK?
3. What type of data do you want to use with AI?
Anything else you'd like to share? (optional)
Step 2. Make six decisions
Work through these with your signer. Each decision becomes a short section of the policy. Under each one is example text from a fictional organization, Riverbend Community Services, that you can adapt.
1. Purpose - why we use AI. Frame it around the time it gives staff back.
Riverbend uses AI tools to give staff time back for the work only people can do. This policy exists so everyone knows what's encouraged, what's off-limits, and who to ask when something is unclear.
2. What we encourage, what needs a conversation first, and what's off-limits. The staff check-in answers go here (see Step 3). Lead with what you want staff to use Claude for, and keep the not-permitted list short. A long list of limits reads as a warning, and staff stop using the ask-first route.
Encouraged. Everyday work in your organization's Claude account, under two standing rules: a person reviews anything before it goes outside the organization, and staff leave out names and identifiers when the task doesn't need them. Examples include:
- Drafting and editing: grant proposals and reports, donor appeals and acknowledgements, newsletters, board memos, job postings
- Summarizing and analyzing: meeting notes, survey results, research and policy scans
- Donor and supporter information: names, contact details, giving history
- Program and client data in aggregate or with identifiers removed
- Internal operations: budgets and spreadsheets, process documentation, planning, translating materials
Ask first. Some work is legitimate but higher-stakes, and usually only a few people or one team need it. Bring the use case to [policy owner] before you start; we'll agree on guardrails together and write the decision down so the next person doesn't have to ask again. Most asks end in "yes, and here's how."
- Client-identifying information: names, service history, assessments, case notes, anything about minors. For some programs, being identified as a client is itself sensitive, so [policy owner] decides once whether client names are ask-first or off-limits for us. Health and disability details stay out unless we have the HIPAA-ready version of Claude; treat immigration status the same way.
- Bulk donor exports, wealth screening or major-gift research on named individuals
- HR and personnel matters: hiring screens, performance write-ups, investigations
- Connecting Claude to a new system of record (CRM, case management, finance) through a connector
- Preparing filings or formal responses to a regulator, auditor or attorney
Not permitted. A short list of hard lines that apply to everyone, with no exception process.
- Entering client health or disability records, unless we have the HIPAA-ready version of Claude
- Using Claude's output as the final decision on a client's eligibility, benefits or services
- Anything that impersonates a real person
- Using a personal Claude account, or any other AI tool, for work covered by this policy
3. How Claude handles our data. A few lines, lifted from Phase 1. Say whether feedback is on or off.
Our Claude account is on Anthropic's [Team/Enterprise] plan. Under Anthropic's commercial terms, by default our conversations and files are not used to train AI models and aren't visible to colleagues unless we share them. Our Primary Owner can export all conversations[; on Enterprise: and our compliance tools can access them through the Compliance API]. Anthropic may process them for internal processes such as safety-related review, product support or incident response (see Anthropic's Data Processing Addendum(opens in new tab)). They're covered by Anthropic's Commercial Terms of Service (or our organization's agreement with Anthropic) [link]. The feedback buttons are [on/off]; [if on: don't submit feedback on conversations that contain client or donor details].
4. A person checks the output. Every version of your policy needs this line. Checking well is a skill: the AI Fluency for nonprofits course(opens in new tab) teaches it as Discernment. Point staff there.
A staff member reviews anything AI produces before it is sent externally, published, or used to make a decision about a person.
Staff who use AI complete the AI Fluency for nonprofits course(opens in new tab) in their first 30 days.
5. Which tools. Use the organization's account. Name the connectors and skills that are on and tell staff to use them: that's where most of the time savings are. Say whether memory is on.
Use Riverbend's Claude account (you'll receive an invitation). Please don't use personal AI accounts for Riverbend work. Connected and encouraged: Google Drive, Gmail. Skills on: [your list] - start with [the one staff asked for most]. Not yet: Salesforce. Ask [policy owner] before connecting anything else. Memory: on. Switch it on under Settings > Memory so Claude keeps Riverbend's context between chats.
6. Policy owner, Primary Owner, signer, review date. Name the policy owner and the Primary Owner on the Claude account.
Policy owner: [Name, title]. Claude account Primary Owner: [Name, title]. Approved by: [ED name], [date]. We'll revisit this in 90 days, or sooner if Anthropic changes how it handles data or we connect a new system that holds client information.
Step 3. Let Claude draft decisions 2 and 5 from what staff said
Staff find a policy easier to recognize and follow when it uses their own words. You're an Owner and this is the account you govern, so it's fine to use it before the policy is signed. Open your organization's Claude account, paste in the staff check-in responses and run this prompt:
I'm writing a one-page AI use policy for a nonprofit. Below are anonymous staff answers to three questions: what they already use AI for, what they'd use it for if they knew it was OK, and what types of data they want to use with it.
Draft two sections for me:
(a) "What we encourage, what needs a conversation first, and what's off-limits." Group what staff already do and want to do into a short encouraged list. Sort the data types they named, plus these fixed rules [no client health or disability records; human review before anything external; no impersonation; no personal AI accounts for work], into a short ask-first list for higher-stakes work and a short not-permitted list. Use their language where you can.
(b) "Which tools and connected systems." Based on what they mention using, suggest which connectors we should approve first and which to hold.
Then write a three-sentence "you said, we decided" paragraph I can send to staff showing how their input shaped the policy. Plain language, warm, no jargon.
[paste staff responses here]
Review what comes back with your signer before it goes in the policy.
Step 4. Get it signed
Send your draft policy from Step 3, plus Phase 1 of this tutorial for the facts behind it, to your signer, and ask for a yes or comments by a specific date. If legal or your board wants the underlying documents, the claims in Phase 1 link to Anthropic's public pages.
For a starting point, use the AI use policy template(opens in new tab) from Step 2. No Claude account yet? Use the Google Docs version(opens in new tab) instead. If you want a fuller policy document, NTEN's AI for nonprofits resource hub(opens in new tab) has two downloadable policy templates (NTEN's and ANB Advisory Group's) plus community examples. The Integration lesson(opens in new tab) in AI Fluency for nonprofits walks you through drafting one step by step. Most organizations under 50 staff won't need more than one page. Larger ones usually start from one of the NTEN templates.
Phase 3 - Roll it out and keep it current
You have a signed policy. Now set the handful of settings that enforce it, then tell staff.
Step 1. Set the few settings that enforce the policy
Most of these are under Organization settings.
| Setting | Where | What to do | On Enterprise |
|---|---|---|---|
| Who's an Owner. | Organization settings > Members | Keep Owners to one or two named people, and make one of them the policy owner from Phase 2. Organization settings > Members shows who holds each role, and the roles table under Before you start explains each one. See roles and permissions(opens in new tab). | Enterprise can also add custom roles. |
| Which connectors are on. | Organization settings > Connectors Organization settings > Connectors > Desktop | Decide your day-one list and add only those. On both plans you can also restrict what each connector may do, organization-wide. On Team, a connector you add is available to all staff, so limiting who uses it is a policy rule. See use connectors to extend Claude's capabilities(opens in new tab). If staff use the Claude Desktop app, turn on the desktop extension allowlist(opens in new tab), then add the extensions you approve. Anything installed before that is removed and has to be reinstalled, so pick a quiet time. | On Enterprise it can be a setting: custom roles let you grant connectors (or individual actions within them) to specific groups. See set up role-based permissions(opens in new tab). |
| Whether projects can be shared and made public. | Organization settings > Data and privacy | Project sharing and public projects are both allowed by default on both plans, so a staff member can make a project visible to everyone in the organization. That's fine for most organizations. Turn Public projects off if teams handle confidential casework. See control project sharing for your organization(opens in new tab). | |
| Sharing outside the organization, and skill publishing. | Organization settings > Artifacts Organization settings > Plugins & skills | In Organization settings > Artifacts, set outside sharing (email invitations and links) to match your human-review rule. In Organization settings > Plugins & skills, check that Publishing is set to Requires review so an Owner approves a skill before everyone gets it. | |
| Memory. | Organization settings > Capabilities | Turn memory(opens in new tab) on for the organization and ask staff to switch it on under Settings > Memory; it stays off for each person until they do. Deleting a chat doesn't delete what Claude remembered from it, though people can delete individual memories. Before you turn memory off for the organization later, check the memory article(opens in new tab) for what happens to saved memory. | Enterprise: settle retention before this step, since your retention setting affects memory. Memory isn't available with HIPAA or public-sector agreements; check who can use memory(opens in new tab). |
| User feedback. | the Rate chats setting under Organization settings > Data and privacy | On or off. Check how yours is set, pick one and note it in the policy (Phase 2, decision 3). See manage user feedback settings(opens in new tab). |
The policy itself. Let staff ask it. If your nonprofit is verified, the Claude for Nonprofits plugin is installed by default and includes an AI use policy lookup skill, so staff can ask Claude "can I use Claude for this?" and get an answer from your rules.
- Save the signed policy where staff can already reach it, such as a shared Drive folder or your intranet.
- The first time someone asks, Claude asks where the policy lives: they point it at the document through a connector or drop it into the chat, and if memory is on, Claude remembers it for next time.
- The plugin needs Skills and Cowork (the mode where you hand Claude a whole task and it works through it across your files and connected tools) turned on for your organization (see Manage plugins for your organization(opens in new tab)).
- To save staff that first step, an Owner can add a line under Organization settings > Organization and access > Organization instructions, for example: "Our AI use policy is the document called AI use policy in the shared Policies folder".
Both plans, if staff use Claude Code: have developers sign in to Claude Code with the organization's account(opens in new tab), so the policy covers developers as well as chat. IT can restrict logins to your organization with Claude Code managed settings(opens in new tab).
Step 2. Tell staff
1. Invite everyone you have seats for, not just the people who asked. The policy says "use our account, not personal ones," so everyone needs an invitation or that line is empty.
- Each invitation takes up a seat the moment you send it, so check your count under Organization settings > Organization and access (Total seats) first (see purchase and manage seats on Team(opens in new tab) or Enterprise(opens in new tab) plans, or on Enterprise ask your Anthropic contact).
- Fewer seats than staff? Invite in waves: start with the teams whose check-in answers showed the most use, tell everyone else when their turn comes, and keep the policy organization-wide from day one.
- For a structured pilot, the launch section of the Enterprise Administrator Guide(opens in new tab) covers champions and phased rollout.
- Send the invitations and the note today; the domain work below can follow when IT is ready.
- Both plans: two ways to add people, and they differ when seats run out.
- By email (Organization settings > Members): each pending invitation uses one of your purchased seats.
- By invite link (Organization settings > Organization and access; on by default on Team, off on Enterprise, not available with SSO) or organization discovery (staff on your domain are prompted to join when they sign up): once your purchased seats are used, each new joiner can add a paid seat automatically (see Find and join a Team or Enterprise organization(opens in new tab)).
- To stay inside your count, invite by email. See manage members on Team and Enterprise plans(opens in new tab).
- Staff whose email is on another domain need that domain added to your allowed domains (the email domains permitted to join, in Organization settings) first.
- Both plans, to stop new personal accounts on your domain: verify your email domain(opens in new tab) (whoever manages your website domain adds one DNS record; it can take up to two days to show as verified) and turn on Restrict organization creation. After that, nobody can create a new personal Claude account with a work address; they join yours by invitation, invite link or organization discovery instead.
2. Communicate, more than once. Send the note below today, then say it again at your next all-staff meeting, ask managers to raise it with their teams, and pin the policy where staff already look. To start, copy Riverbend's and swap the brackets (drop the ask-Claude line if the plugin isn't on for your organization):
Hi all - we now have an AI use policy, shaped by what you told us recently (thank you). Short version: [link to policy].
You'll get an invitation to [organization]'s Claude account today. Use it instead of personal AI tools for [organization] work.
[You said / we decided paragraph from Phase 2, Step 3.]
Questions about what's OK: ask [policy owner], or ask Claude "can I use Claude for this?" Something not working: [support route].
Want to learn how to use it well: the Claude for Nonprofits session for staff: A Staff Guide to Making Claude Useful on Day One.
Step 3. Keep it current
A week after the invitations go out, open Organization settings > Members: resend anything still pending, then open Analytics(opens in new tab) from your user menu to see who has started. Then put a 90-day reminder in your calendar. Revisit sooner if:
- Anthropic changes how it handles data. Follow the Help Center release notes(opens in new tab) and in-product notifications. For the source documents, click Subscribe to updates on the Trust Center(opens in new tab), and keep an eye on the Privacy Center(opens in new tab) and the Commercial Terms(opens in new tab).
- You want to connect a system that holds client or donor data
- Staff keep asking the policy owner the same question, and the policy doesn't answer it
What's next
Enterprise admins: continue with the Claude Enterprise Administrator Guide for configuration in depth. Everyone: send staff the Claude for Nonprofits session for staff, A Staff Guide to Making Claude Useful on Day One(opens in new tab), along with the note above. Questions after reading this: the session for admins, An Admin's Guide to Data Handling and AI Use Policy(opens in new tab), walks through this tutorial with live Q&A.
Learn more
- Getting started with Claude for nonprofits(opens in new tab): nonprofit pricing, verification and the nonprofit connectors, from Claude Academy.
- AI Fluency for nonprofits(opens in new tab): the full course from Anthropic and GivingTuesday. Its Integration lesson is the policy-drafting exercise referenced in Phase 2.
- Claude 101(opens in new tab): the self-paced introductory course on Claude Academy, for staff once they have their invitation.
- Is my data used for model training?(opens in new tab) and How long do you store my organization's data?(opens in new tab): the two Privacy Center articles to forward to whoever signs.
- Anthropic Trust Center(opens in new tab) and the Data Processing Addendum(opens in new tab): certifications, sub-processors, security documentation and the contractual data terms.