Each time, Claude checks the organization’s own AI use policy and tells her what it says. She connects the tools and shares the list, and Claude drafts a letter for each donor.
Loading
“Can I put our donor list into Claude?” A development associate has thank-you letters to write and takes care with donor information, so she asks before connecting any tools or sharing the list.
Each time, Claude checks the organization’s own AI use policy and tells her what it says. She connects the tools and shares the list, and Claude drafts a letter for each donor.