Loading

Plan a year-end campaign with Claude

A year-end campaign on five hours a week. An operations lead at an organization with no marketing staff has a year-end campaign to plan.

Claude Cowork

Claude builds a plan that fits her hours and drafts the appeal in the organization’s voice, after checking that the parent in the story agreed to share it. Before it goes out, Claude flags the tax wording for an accountant to confirm and says it can’t find a source for one impact number. After the campaign, she gets a short board deck built from the results.

Loading