Loading

Hire and onboard a new team member with Claude

From open role to first 90 days. An operations manager has an open seat for a development associate.

Claude Cowork

Claude builds the hiring packet: job post, interview guide and screening rubric. Once she makes the hire, Claude plans the first 90 days, starting with the paperwork and setup before day one. When the new associate asks if she can keep a donor’s gift card, Claude answers from the handbook.

Loading