Welcome to the Claude for nonprofits community. This guide provides everything you need to successfully launch and scale Claude at your organization.
The framework below is flexible and self-paced. Move through the phases at whatever speed works for your team.
Phase 1: Foundation (technical setup and access)
Key resources
- Getting started guides(opens in new tab) covering SSO, user management, and technical configuration
- Driving adoption at your organization(opens in new tab) course with customizable templates for change management
- Deploying Claude Enterprise with confidence(opens in new tab) course on the five decisions that shape a rollout, for Enterprise plans
Recommended actions
- Complete user management and technical configuration (SSO, plus SCIM on Enterprise plans)
- Set data retention and sharing policies
- Define success metrics using your usage analytics dashboard and surveys
- Plan your change management strategy with success criteria
Implementation tips
- Identify an implementation leader to complete adoption training
- Acknowledge challenges early and maintain open communication
- Establish Slack or Teams channels and office hours with designated ownership
- Bookmark the Claude help center(opens in new tab) for technical support
Phase 2: Activation (first users and early wins)
Key resources
Recommended actions
- Create shared projects and upload Claude documentation
- Recruit 3–5 champion team members for pilot feedback
- Select use cases strategically: start with a horizontal productivity win, then add department-specific cases
Implementation tips
-
Launch Slack or Teams channels for ongoing discussion
-
Host 30-day retrospectives to capture lessons learned
-
Use Claude itself to facilitate planning. Try a prompt like:
Help me design a 30-day pilot plan for introducing Claude to our fundraising team. Include milestones, success metrics, and potential challenges.
-
Send baseline surveys to track progress and use cases
Phase 3: Acceleration (scaling and integration)
Key resources
- Use case library(opens in new tab)
- View usage analytics for Team and Enterprise plans(opens in new tab)
- MCP connector directory(opens in new tab)
Recommended actions
- Build a weekly use case spotlight schedule
- Track activity metrics in your usage analytics dashboard and with surveys
- Enable appropriate connectors and capabilities in admin settings
Implementation tips
- Monitor leading indicators: weekly active users %, users with 10+ chats %, project adoption %
- Share success stories internally on a regular basis
Phase 4: Expansion (advanced use cases and impact)
Key resources
- Claude train the trainer program(opens in new tab) (self-paced course)
- Case studies hub(opens in new tab)
Recommended actions
- Run internal train the trainer programs to build expertise
- Identify new organizational functions interested in Claude adoption
Implementation tips
Sustainable adoption means building internal expertise. As AI becomes embedded in role expectations rather than remaining optional, your trained champions become the peer support network that scales organizational impact.
Note: There's no "right" timeline for implementation. Whether you're moving quickly toward organization-wide adoption or taking a measured, department-specific approach, we're here to support your journey.