Claude Tag is Claude working in your team's Slack channels, with its own accounts in your tools. People tag Claude the way they'd tag a colleague, and Claude Tag picks up the work and follows through in the thread. Hand it standing work and it runs on its own: a Monday-morning routine posts its report before anyone opens Slack. Out of the box, anyone in your Slack workspace can tag Claude, whether or not they have a Claude account, and Claude Tag answers using your team's connected tools, from Google Drive to BigQuery to GitHub. By the end of this guide you'll have paired the workspace, decided who can use Claude Tag, connected its tools, capped its spending, and planned the rollout.
1. Before you start
You will need:
- A Team or Enterprise plan: individual plans and third-party deployments don't qualify (the prerequisites(opens in new tab) cover what to do if you don't have one).
- An Owner (or Primary Owner) in the Claude organization that will hold the pairing: pairing is Owner-only, and so are access bundles unless you're on Enterprise, where a Claude Tag admin (a member whose custom role has the
Claude Tag Adminpermission) can manage them and a channel manager can create one for their assigned channel (section 4). Owner status in another Claude organization does not apply. - A Slack workspace admin: installs the app and generates the pairing code. On Enterprise Grid, a Grid org admin also qualifies. The code is single-use and expires 15 minutes after generation, so coordinate to be online at the same time. This person can be the same as the Owner.
- A funded usage balance: on a Team plan, Claude Tag won't answer in channels until your organization's usage balance is funded. How channel work bills, and the card-billed vs. invoiced difference, is in Set a spend limit(opens in new tab).
- An IP allowlist entry, filed early: if a connected service restricts by source IP, add Anthropic's published egress range now; enterprise allowlist changes can take days, and every connected service must be reachable from the internet (network requirements(opens in new tab) has the range).
- A Claude organization without Zero Data Retention (ZDR), customer-managed encryption keys (CMEK), or Anthropic's HIPAA configuration for Claude Code and Cowork in local mode: none of these permits Claude Tag. If other Claude products need them, ask your account team about a separate Claude organization to hold the Slack pairing.
- On an Enterprise plan,
Enable Claude Tagon: launching Claude Tag (section 3) turns on this switch, at the top of the Claude Tag admin page (Enable Claude Tag for your organizationon the earlier admin page). While it's off, every mention and direct message (DM) gets a reply that Claude Tag has been turned off for your organization. An Owner can turn it on. Where the Claude Tag docs mentionEnable Claude Tag in Slackat the top of the Claude Tag admin page, they mean this switch, not the one with that name on the Slack page (section 4). - One Claude organization to hold the pairing: a Slack workspace (or Enterprise Grid) pairs with one Claude organization at a time. If your company has multiple organizations, determine which one holds the pairing before you connect.
The six decisions you own
- Where Claude Tag lives: the paired workspace and which channels it works in (sections 3–4).
- Who steers it: Owners hold the admin controls (on Enterprise, they can share most of them through a custom role); channel members shape their own channel from within it (sections 4–5).
- What it can touch: repositories, credentials, connections, and plugins, organized into access bundles and scoped to different levels (section 4).
- How it behaves: ambient or mention-only, set with the
How Claude participateschoice on each channel'sConfigurepage, plus written instructions (section 5). - What it remembers: channel and workspace memory that you can open, edit, and delete (section 5).
- What it costs: a monthly ceiling for the organization and a limit per channel (section 6).
When a question about Claude Tag comes up later, start by working out which of the six it touches.
2. The map: five surfaces, three scopes
Claude Tag's settings are spread across several pages in claude.ai and Slack, each controlling a different type of configuration.
| Surface | Who changes it | What it controls |
|---|---|---|
| The Claude Tag admin page, under Organization settings › Products | An Owner (on Enterprise, a Claude Tag admin can manage most of it; section 4) | Access, custom instructions, the default model, and where Claude Tag may operate, per scope, plus each channel's How Claude participates choice |
| The Usage page, under Organization settings › Usage | An Owner | The organization spend limit, per-channel limits, and the per-channel spend breakdown |
The Configure link, in the footer of Claude's replies in Slack (Grid-shared channels have no Configure link) | Channel members in your Claude organization | That one channel's How Claude participates choice, its instructions, and its plugins (an Owner or a Claude Tag admin can block member edits to this page) |
| Personal connectors(opens in new tab) on claude.ai | Each user | Which of their own tools apply in their one-to-one direct messages with Claude Tag and, after they allow it, for their own tasks in a channel or group DM |
| The Analytics page, under Analytics › Claude Tag | Anyone who can view the Analytics dashboard | Read-only: spend to date and projected, spend by channel, and spend by kind of work |
Channel memory and individual routines aren't created on a settings page: you shape both by talking to Claude Tag in the channel. An Owner can review both (memory files from the ⋯ menu on a workspace's or channel's page, section 5; routines from the Activity page's Scheduled work tab, section 7). The settings map(opens in new tab) is the one-page reference.
Access is granted in scopes, and scopes inherit downward
Access is packaged into access bundles: named sets of connections, repository grants, domains, plugins, and instructions. Bundles attach to scopes. There are three scopes:
- The Slack page: the organization-wide root that every channel gets.
- A workspace: everything Claude Tag does in that paired workspace.
- A single channel: just that one room.
Scopes stack downward, so a channel sees the union of everything above it plus its own:
- Narrower scopes only ever add: detaching a channel's bundle removes only that channel's additions; the workspace's and the Slack page's bundles still apply there.
- Same host, two credentials, the narrowest scope supplies the credential: channel beats workspace beats the Slack page, with no fallback. If the winning credential returns a 401 or 403, Claude Tag does not quietly retry with the next one.
- Custom instructions concatenate top-down: Slack first, then workspace, then channel. A channel's instructions add to what's set above it.
- A thread keeps what it started with: a running thread keeps the skills, plugins, and custom instructions it began with, while connections and domain rules apply on every request, so a connection added mid-thread works if you name the service. After any configuration change, test from a new top-level thread.
3. Get live: the setup flow, screen by screen
Aside from two moments in Slack itself (installing the app and sending the connect message) and, if you connect GitHub, installing the Claude GitHub App, every setup step runs on one page: claude.ai's Organization settings › Products › Claude Tag (claude.ai/admin-settings). Your pairing is saved if you leave, but your choices on the Launch step aren't.
Step 1. Pair your Slack workspace
Pairing takes one code. It links your Claude organization to Slack, and Claude Tag joins the workspace like a new member with its own profile.
- Add the Claude app to Slack from the Slack Marketplace. A Slack workspace admin does this.
- Invite Claude and send
@Claude connect: in a channel with no guests that belongs only to this workspace, run/invite @Claude(Claude posts a short welcome), then send@Claude connectas a new message with no other text. Claude Tag can decline to reply in guest channels. Claude replies with a one-time pairing code that only you can see. - Paste the pairing code into the
Paste the pairing codefield on this screen;Connected toand your workspace name appear when it's accepted. - Click
Pair workspace.
Where Claude Tag can reply
Pairing covers the whole workspace: after launch, people can tag Claude Tag in any channel it has joined. It joins the public channels you select at launch, if the Launch step lists any; after that, members bring it in one channel at a time, and it joins on its own only where an admin has set an auto-join channel-name rule (section 4). To keep it to channels you choose, for a pilot for example, see Limit Claude Tag to specific channels(opens in new tab). How members add it, and how those joins appear in Slack's audit log, is covered in What the Claude Slack app can access(opens in new tab).
The console shown is an illustration of a fictional company; all names and numbers are invented.
What access pairing grants
Pairing grants Claude Tag no one's existing access. It takes nothing from:
- The Slack admin who installs the app
- The Owner who redeems the code
- Any workspace member's connected tools
It creates a new participant in Slack, tied to your Claude organization, and that participant has no access to your external systems until an Owner (or, on Enterprise, a Claude Tag admin or a channel manager) adds connections. A member's own connectors are separate: they can serve that member's own requests once the member allows it (see Connections and connectors, below).
Pairing on Enterprise Grid
On Slack Enterprise Grid, when a Slack Org Owner or Org Admin sends @Claude connect, the reply carries two codes: workspace_… pairs one workspace, and enterprise_… pairs the whole grid. One-to-one DMs work only for people whose home workspace is paired, so pair the grid if they should work for everyone. The pairing steps in the setup docs(opens in new tab) cover both codes and have the complete walkthrough.
After launch: Claude Tag's first tools
Setup doesn't ask for your other tools: you give Claude Tag access to them after launch (Give Claude access to your tools(opens in new tab)). In those tools, Claude Tag works with its own account, so it acts as itself, not as you.
Connections and connectors
A connection is Claude Tag's; a connector is yours. The tools you connect on the Claude Tag admin page become connections: Claude Tag's own sign-ins, shared by the workspace or a channel, recording every action under Claude Tag's name for audit and revocation. A connector is a tool on your own claude.ai account, listed under your connectors(opens in new tab): private to you, and used in your one-to-one direct messages with Claude Tag.
Claude Tag can also offer to use your connectors for a task you asked for in a channel or group DM, after you allow it, and never for anyone else's request. The boundary otherwise runs both ways: your connectors don't do the channel's shared work, and a channel's connections don't follow anyone into a DM.
Step 2. Connect GitHub
If your GitHub organization doesn't yet have the Claude GitHub App(opens in new tab), this step appears, and an owner of your GitHub organization installs it here (the setup docs(opens in new tab)).
Grant repositories after setup
The Connect GitHub step only installs the Claude GitHub App. You grant repositories afterward on the Claude Tag admin page, for all of Slack, a workspace, or a channel.
Treat grants for all of Slack or a workspace as a floor: a bundle bound to a workspace or channel adds repositories on top, and narrower scopes only ever add. The real ceiling is upstream of any bundle, in the Claude GitHub App installation's repository selection on github.com.
You can skip Connect GitHub during setup, then install the app and grant repositories later. See granting repository access(opens in new tab).
After launch: create accounts for Claude Tag's other tools
Claude Tag needs its own account in a tool before it can do the channel's shared work there. A member's own connector to that tool can still serve their requests once they allow it. The account is usually an email address Claude Tag can be invited with; some tools that do not support email accounts offer service accounts instead, which serve the same purpose.
Create the account and paste its keys
The work is four sub-steps:
- Create an email address for Claude Tag.
- Invite it to each tool the way you'd invite a new hire (scoped to only what it needs).
- Create an API key as Claude Tag in each tool.
- On the Claude Tag page, under
Claude’s access, select theClaude’s connectorstab, which lists Claude Tag's connections, and add each key. A service's first key is on in every channel once you save it, so read where a new connection applies(opens in new tab) first.
The setup docs(opens in new tab) detail each sub-step; work one tool end to end before starting the next.
Limit what each account can reach
For the recommended account pattern per service type, and how to limit each account to only the folders, projects, or spaces Claude Tag should reach, see creating a dedicated account per service(opens in new tab); the per-service connection guides(opens in new tab) have the exact credential fields and allowed-website values per tool.
Step 3. Buy usage credits
Claude Tag runs on usage credits: its channel messages and tool actions draw from your organization's usage balance.
Load the credits on this setup screen:
- Type an amount ($5 or more).
- Confirm the total.
Buy nowcharges your saved card.
You can skip and fund later from the Usage page, but Claude Tag stays silent in channels until the balance is funded. See Set a spend limit(opens in new tab).
Step 4. Launch Claude Tag
If the step lists public channels, select at least one; Launch Claude Tag stays unavailable until you do. One more decision, unless you paired a whole Enterprise Grid: the Let members know they can now tag Claude toggle, which has Claude Tag DM each member to say it's available. Those messages do not count toward billing. The toggle is on by default; turn it off until your pilot channel is running well and you want wider adoption.
Then press Launch Claude Tag.
4. Access and identity
After launch, come back to the Claude Tag page (claude.ai's Organization settings › Products › Claude Tag). It's your control room:
- The enable switch for the organization
- The
Who can tag Clauderow, whoseEditlets you choose who may use Claude Tag - The
Direct messagesrow, whoseEditopens theAllow direct messagestoggle - The included-usage meter if you started on a promotion
- Below them,
Claude’s access, whoseChannelstab has a page for Slack and for each workspace and channel
One setting decides who may use Claude Tag
On the Claude Tag page, click Edit on the Who can tag Claude row, choose an option, and click Save. The setting decides who can use Claude Tag, and it applies to channels and direct messages alike:
Anyone in your connected Slack workspaces(the default): anyone in the workspace can use Claude Tag in channels, whether or not they have a Claude account, and so can the other company's people in a Slack Connect channel where it answers. Someone who hasn't connected a Claude account, other than a Slack guest, can also DM Claude Tag one-to-one for a limited time on your organization's bill (section 6); after that, Claude Tag asks them to connect one, and their one-to-one DMs then run on that account (the identity model below). In a group DM they can ask without connecting one, and the per-person limits in section 6 don't apply.Only members of your organizationon a Team plan,Only roles with Claude Tag accesson Enterprise: only Slack users who have connected a Claude account in your organization can use Claude Tag. On Enterprise, their role must also grant Claude Tag access. On a Team plan, people from another company can sometimes still use it in a Slack Connect channel. To stop Claude Tag answering there, setHow should Claude work in channels with gueststoRestrict.
On Enterprise, every built-in role already grants the Claude Tag in Slack capability, so in an organization with no custom roles, choosing Only roles with Claude Tag access simply limits Claude Tag to your organization's members. To narrow further, create a custom role that grants or withholds the capability; see restrict by role on Enterprise(opens in new tab).
The Slack page's Advanced tab, under Access, has a Who can tag Claude row too, and its Edit takes you to the setting on the Claude Tag page. If your organization sits under a parent enterprise organization, that Access group also offers Restrict to your verified domains. Each connected workspace has a Disconnect under Connected workspaces on the Slack page's General tab. Disconnecting starts deleting that workspace's Claude Tag data right away (your access bundles stay), so read disconnect a workspace(opens in new tab) before you use it. See restricting who can use Claude Tag(opens in new tab).
Three settings that are easy to mix up
| # | Setting | What it controls | Where you set it |
|---|---|---|---|
| 1 | Who can invoke it | Which people can address Claude Tag at all | The Who can tag Claude row on the Claude Tag page (above) |
| 2 | Where it answers | Which channels and workspaces respond | Each scope's enable switch (Enable Claude Tag in Slack on the Slack page, Enable Claude Tag in this workspace, or Enable Claude Tag in this channel); its Claude Tag version under Advanced: New or Inherit (use the parent scope's value); a scope still on Legacy, the earlier per-user Claude in Slack, answers in channels only with a retirement notice (see below); in channels with guests or Slack Connect channels, also How should Claude work in channels with guests (Guests and Slack Connect, below) |
| 3 | What it can touch | Credentials and repositories | Access bundles bound to scopes, the only one of the three that controls credentials |
Scope switches and Inherit
Turning a scope's switch off stops Claude Tag there; a workspace or channel with its own On setting stays on even when the scope above it is off. On the Enterprise plan, launching setup for a single workspace turns that workspace's own switch on.
To make a scope follow the one above it again, set its Claude Tag version under Advanced back to Inherit while its switch is on, or use the Use inherited setting link under its switch (an "Inherited: On" or "Inherited: Off" byline there shows what the scope above passes down until you set the switch yourself).
On the Team plan you usually see a single Enable Claude Tag in Slack switch on the Slack page (Enable Claude Tag on Default Slack on the earlier admin page) and no per-scope switches (see the exceptions(opens in new tab)); it turns Claude Tag on or off in the channels of every connected workspace at once.
Guests and Slack Connect
Claude Tag is off in any channel that includes a Slack guest unless the scope's How should Claude work in channels with guests is set to Channel only or Full access. Under Channel only and Full access alike, guests can read what Claude Tag posts there. Under Channel only, treat the channel's own instructions, and those in any bundle attached directly to it, as visible to them; under Full access, treat everything the scope inherits as visible too.
The same setting decides whether Claude Tag answers in Slack Connect channels, the ones your workspace shares with another company, so a scope you've opened to guests also answers in its Slack Connect channels. Under Restrict, the default, it stays silent there. Under Channel only or Full access, it answers, but with limited access either way: no memory, skills, repositories, or workspace search, and nothing inherited from the workspace or the organization except a bundle attached specifically for Slack Connect channels.
Where it answers, treat the channel's instructions and everything Claude Tag can use there as available to the other company: their people can read its replies and, unless you're on an Enterprise plan and have set Who can tag Claude to Only roles with Claude Tag access, ask it for help with its connectors there. Before you turn it on in a Slack Connect channel, or share a channel where it's already on, check the bundles listed on the channel's page and remove the channel from any bundle you don't want used there. For exactly what it can use there, which bundles apply and when it still won't answer, see Slack Connect channels(opens in new tab).
Grid-shared channels
Claude Tag answers in a channel shared across Enterprise Grid workspaces that are all paired to your Claude organization, and doesn't answer when they're paired to different ones. If one of the workspaces isn't paired to any Claude organization, it can answer when the app is installed for the entire Slack organization. Where it answers, it uses just the Slack page's settings (workspace and channel bundles, instructions, and memory don't reach it). See grid-shared channels(opens in new tab) for the guest check, the refusal cases, and why there is no per-channel override.
The Legacy version
Legacy is the earlier Claude in Slack; skip this if your organization never used it. Legacy no longer answers in the channels of a paired workspace, and you can't switch a scope to it. One-to-one direct messages aren't affected, but Claude Tag doesn't answer group DMs in a workspace still set to Legacy.
A channel still set to Legacy, directly or by inheriting it, answers a mention only with a notice that the legacy bot is retired. To bring Claude Tag back there, set Claude Tag version to New on the channel, or on the scope it inherits from: its workspace, or the Slack page (Default Slack access on the earlier admin page). See migrating from the earlier Claude in Slack(opens in new tab).
Claude's access: pick a scope, read its access
Under Claude’s access, the Channels tab lists your scopes, and each scope has a page of its own.
The Channels tab: your scopes
- The Slack page: at the top is
Slack, the organization-wide root. Each paired workspace sits under it with its channels underneath. - Channels appear automatically: whenever Claude Tag is added to a channel in Slack, that channel shows up here as a scope under its workspace, with nothing to create on this page. The search field finds one by channel name or ID.
- Add the rest yourself: a public channel Claude Tag isn't in yet can get its page early, from
Channels Claude isn’t inin the search results; attach to a channel(opens in new tab) covers the private-channel caveat.
A scope's page
Each scope's page has a General tab, with the enable switch and the instructions, and an Advanced tab (below). A workspace's or channel's General tab also holds Model, and a channel's holds How Claude participates too:
- Model: the model new sessions start on, drawn from the models your organization allows for Claude Code. A scope without its own setting inherits its parent's. For the whole organization, the setting is the
Modelrow on the main Claude Tag page. - How Claude participates (a per-channel setting; workspaces and the organization have no such choice):
Respond automaticallyby default; pickOnly when @-mentionedand Claude Tag replies in that channel only when mentioned. Channel members can also change this by asking Claude Tag in Slack, unlessChannel member editsis set toBlock.
Each page's Claude’s access table lists every connection (shown as a connector), plugin, skill, repository, and bundle that reaches the scope, with an Inheritance column saying where each comes from. These are Claude Tag's own connections, not anyone's personal connectors (section 3's boundary). Add gives the scope a single item without a bundle, and check or remove what a place has(opens in new tab) covers removing each item.
Reading a scope's access
A channel's Claude’s access table is the resolved answer: every connection and repository this channel ends up with after the channel's bundles, the workspace's, and the root's are unioned together, each labeled with where it came from. When someone asks "Can Claude reach Datadog from this channel?", open the channel's page and read its table instead of reasoning about inheritance. It covers the channel's shared work; a member's own connectors aren't listed there.
Which credential acts on a host is rule-governed: Claude Tag uses the narrowest scope's credential, with no fallback to a broader one. Keep the map just as legible within a scope by binding one credential per host per scope; then the table reads one-to-one, for you and for any security review.
The console shown is an illustration of a fictional company; all names and numbers are invented.
The rest of a scope's settings live under Advanced
A scope's Advanced tab holds Claude Tag version: New, plus Inherit on workspaces and channels (a scope can no longer be switched to Legacy; see The Legacy version, above). Team organizations with a single switch on the Slack page (see Scope switches and Inherit, above) don't have this setting. Other Advanced settings include:
- Auto mode allow rules: plain-sentence rules that pre-approve actions Claude Tag's permission checker would otherwise flag or stop. Rules inherit downward, so keep each one narrow (auto mode allow rules(opens in new tab) has the form and an example).
- Environment: the cloud environment the scope's sessions run in, which sets their network access level (see Credentials never reach the sandbox, below).
- Channel name rules: two pattern lists on the Slack page and each workspace's page: blocked channel patterns keep Claude Tag out of channels whose names match, and auto-join channel patterns add it to new public ones.
- How should Claude work in channels with guests: three values.
Restrict, the default, means Claude Tag doesn't reply wherever a guest is present;Channel onlylets it answer with only what's set directly on the channel (its own instructions and connections, plus any bundle attached directly to it; treat those as in use while guests are present, and check the channel's bundles before you open it to guests), with nothing inherited from the workspace or the organization, no memory or skills, and the standard environment in place of the scope's own (how Channel only works(opens in new tab) has the full exclusion list);Full accesslets Claude Tag use everything the scope gives it. Even onFull access, workspace search is unavailable while a guest is present, andChannel onlytakes effect only on scopes set toNew. This setting also decides whether Claude Tag answers in Slack Connect channels, with limited access (see Guests and Slack Connect, above). - Channel member edits: whether channel members can edit this channel's settings from the
Configurelink in Slack.Blockon a workspace's page or the Slack page makes the wholeConfigurepage read-only for members across every channel beneath it, and Claude Tag declines to changeHow Claude participateswhen anyone asks in Slack (section 5 has the details). A channel manager (on Enterprise, someone an Owner or a Claude Tag admin has delegated that channel's setup to) can still edit the instructions and the default model, and changeHow Claude participates, regardless of this setting.
Several of these offer Inherit, which follows the scope above. A scope with no Environment of its own can still run sessions on an environment set on the workspace or the Slack page (see which environment a channel's sessions use(opens in new tab)), so check those too when one channel behaves differently from its siblings. See which settings admins control(opens in new tab).
Inside a bundle, and who can edit what
Click a bundle to open it. Its page has:
- What's in it: the connections (listed as connectors), repositories, domains, and plugins the bundle carries, each added with
Add; pick a service, or useCustom connectorfor anything with an API. A connection'sEditcan narrow what it may do by HTTP method and path (add a connection(opens in new tab)). A domain lets a host through with no credential attached. A domain entry takes the host, plus a port when the service isn't on 443, and allows only read requests until you change its methods(opens in new tab). - Where it applies: every place the bundle reaches.
- Instructions: text that rides along wherever the bundle applies.
Check Where it applies before you edit a shared bundle.
Who can do what
The built-in Admin role in your Claude organization can't do any of these:
- Pair a workspace
- Manage access bundles
- Open the Activity page or memory files
Those need an Owner (on Enterprise, a Claude Tag admin can also manage access bundles; see below). The built-in Admin role can't set spend limits either. An Owner sets those on the Usage page. On Enterprise, an Owner can delegate in two ways: a Claude Tag admin can administer most of Claude Tag, and a channel manager takes on the setup of the channels assigned to them (both below). Delegate Claude Tag administration(opens in new tab) has the steps for giving a member the Claude Tag Admin permission, including the permissions to add for someone who is an Admin today, because changing their role to Custom takes them off the built-in Admin role.
| Who | What they can do |
|---|---|
| A Claude Tag admin (Enterprise) | Most of the Claude Tag admin page: access bundles (create, edit, and attach to the organization, a workspace, or a channel); workspace and channel settings, such as instructions and the default model; the switches that turn Claude Tag on or off for every channel, a workspace, or a channel; channel managers, if the admin's role also sets Identity & Access to Can manage; and a scope's guest setting, to Restrict or Channel only |
| A channel manager (Enterprise) | Create a bundle for an assigned channel and edit that bundle's connections and plugins (not its repositories, domains, or instructions), plus the channel's own instructions and default model, and, from the channel's Configure page, repositories their own GitHub account is an admin of; organization and workspace settings are read-only for them, and they can't pair a workspace |
| Channel members | Work from inside the channel: memory, routines, the Configure page |
Even on Enterprise, these stay Owner-only: the switch at the top of the Claude Tag page that turns Claude Tag on or off for the whole organization, Allow direct messages, Who can tag Claude, pairing or disconnecting workspaces, channel name rules and the bundles on them, Channels Claude can search, and Full access or Inherit for guests.
The full table is in the docs; see permissions by role(opens in new tab).
The identity model: Claude Tag acts as itself by default
In a channel, Claude Tag acts with its own service accounts:
| Where | Claude Tag's account |
|---|---|
| In Slack | The Claude app |
| On code | The Claude GitHub App |
| In every other tool | The service account you provisioned |
Claude Tag doesn't use the requester's own access for a channel's shared work. Two things follow: every action taken through the channel's connections is attributable to Claude Tag, which makes audit clean; and least privilege becomes a decision you make when you connect each tool. Three points to carry into that decision:
- Its own accounts: the channel's own connections give everyone in it the same capability, so the shared work doesn't change based on who asked. (A member's own connectors can additionally serve that member's own task, with their approval.)
- Grant read broadly, write narrowly: read-only connections across the tools your teams work in are a sound day-one default. Add write access per team's bundle, only where you want Claude Tag changing things, and revisit as it earns trust.
- Keep a human as the approver: pull requests Claude Tag opens are authored by the Claude GitHub App, so required-review branch protection still demands a human approval. But it no longer keeps the asker from approving their own request, because GitHub blocks only the PR's author (under Legacy, the asker was the author). To make sure a second person reviews Claude Tag's work, require two approving reviews in the branch protection rule, and dismiss stale approvals on new commits.
Direct messages are the exception. A one-to-one DM has no channel to scope it to, so for someone who has connected a Claude account it runs on that account, with their personal connectors, billed to their seat, and attributed to them, except for pull requests: the Claude GitHub App authors those from DMs too, though it can only reach repositories connected on that user's own account. Someone who hasn't connected a Claude account, other than a Slack guest, can also DM Claude Tag one-to-one for a limited time, on your organization's bill (section 6). That DM runs as Claude Tag itself, with the access bundles a channel they created in that workspace would get and no personal connectors. A group DM, a Slack conversation among several people that includes Claude, works like a channel instead: Claude Tag uses its own service accounts with the workspace's and the organization's access (not any one channel's), and the work bills to your organization.
Channels and group DMs are the shared, service-identity surface and one-to-one DMs are personal, with two exceptions. When a member's own connectors serve their request in a channel or group DM, that work runs with their permissions and under their name. And a one-to-one DM from someone who hasn't connected a Claude account runs as Claude Tag. See how agent identity works(opens in new tab).
Credentials never reach the sandbox
Each channel task runs in an isolated sandbox, one per thread, and that sandbox holds no keys. In an Anthropic-hosted environment, when the work needs an outside system the request crosses Agent Proxy, the network boundary, which checks it against your rules and attaches the matching credential there. The model and the sandbox are not handed the key.
A request that matches no connection rule, no domain entry, and no environment setting is blocked, and only HTTP and HTTPS cross at all. See security and data handling(opens in new tab).
What Claude Tag can reach: the environment layer starts at the Trusted access network level, a documented set of package registries and developer hosts. For broader access, create an organization-shared environment from the Cloud environments page in Organization settings with a more permissive level (Full access allows any domain) and pin it on the scope. Do not create it at claude.ai/code, where environments belong to your individual account and never appear in the picker.
Allow-all egress, a * domain entry with its ports listed, lets any host through on those ports with no credential, for the methods the entry allows; see allowing all hosts(opens in new tab).
Web search runs on Anthropic's servers, outside all these layers; web search vs. network requests(opens in new tab) explains why Claude Tag can quote a page it can't open.
For companies that handle PHI
If anyone in your Slack workspace handles protected health information (PHI), configure Claude Tag so that it cannot read, search, or connect to places that might include PHI. Claude Tag is not a HIPAA-eligible service under Anthropic's Business Associate Agreement (BAA). Do not submit PHI to Claude Tag.
If your Claude organization has Anthropic's HIPAA configuration applied to Claude Code and Cowork in local mode, Claude Tag isn't available in that organization; ask your account team about a separate Claude organization, without that configuration, to hold the Slack pairing (section 1). The Claude Tag documentation carries the fuller procedures: see Use Claude Tag at a healthcare organization(opens in new tab).
Retention and deletion
Claude Tag retains channel memory and session transcripts(opens in new tab) (the Zero Data Retention item in section 1), so treat "what Claude can reach" as the boundary to design. Deleting a memory file doesn't delete transcripts, and there is no control that deletes a single thread's transcript.
The deletion controls run from largest to smallest: disconnecting a workspace deletes the workspace's Claude Tag data (sessions and transcripts, memory, channel routines, published artifacts, scopes, and members' account links; the Disconnect control itself is under Connected workspaces on the Slack page's General tab, above), and removing a channel's scope (Remove this scope in the ⋯ menu on the channel's page, if the menu lists it) deletes that channel's transcripts, memory, routines, and published artifacts.
Removing a channel's scope doesn't reach what the channel's sessions left elsewhere: notes saved to shared workspace memory or transcripts in other channels (disconnecting the workspace does delete those). And neither control reaches the pages, tickets, and pull requests Claude Tag created in your connected tools; those live in those tools and are yours to clean up.
What to do if PHI reaches a channel
If PHI does reach a channel, follow Anthropic's steps for PHI posted where Claude can read it(opens in new tab), alongside your own incident-response, HIPAA, retention and legal-hold obligations. When you email Anthropic as part of those steps, leave the PHI itself out.
The recommended configuration
- Run Claude Tag as an allowlist: turn off
Enable Claude Tag in Slackat the top of the Slack page'sGeneraltab (Claude's access › Channels › Slack), set any workspace or channel that has its own On setting back toInherit(theUse inherited settinglink under its enable switch, orClaude Tag versionunderAdvanced; on the Enterprise plan, launching setup for a single workspace turns that workspace's switch on), then turn onEnable Claude Tag in this channelon only the channels you approve. A mention anywhere else gets a disabled notice instead of a reply. Per-scope switches are an Enterprise-plan capability. A Claude Tag admin can change them andEnable Claude Tag in Slacktoo, so give theClaude Tag Adminpermission only to people you trust to approve a channel as PHI-free. A Team plan has name-based blocked channel patterns(opens in new tab), and Team plans can't enable HIPAA. If PHI may be present in your workspace and you're on a Team plan, don't deploy Claude Tag in that workspace. Whichever plan you're on, turn offAllow direct messagesso every interaction happens in channels, where the controls and deletion ladder above apply; the toggle covers group DMs too, and a one-to-one DM from a member who has connected a Claude account runs on that account, with their personal connectors. Turning DMs off doesn't keep members' own connectors out of channels (see "Never connect PHI-bearing systems," below). See allowing or disabling direct messages(opens in new tab). - Keep Claude Tag out of PHI's path entirely: with its own Slack access, Claude Tag can read a channel's full history only where it has been added (a member's own Slack connector is covered in the next bullet), so never invite it to a PHI-bearing channel. It can, however, keyword-search public channels across the workspace from the channels it works in that have no guests and aren't Slack Connect channels; that search is the same keyword search any workspace member has, so the allowlist only keeps PHI out of Claude Tag's reach if your workspace policy already keeps PHI out of public channels. If you can't rely on that policy, pair Claude Tag with a separate Slack workspace that has no PHI rather than one in which PHI may appear. Approve PHI-free channels only. In a Slack Connect channel, one your workspace shares with another company, Claude Tag replies only where the channel's
How should Claude work in channels with guestsvalue, on the channel or inherited, isChannel only, which an Owner or a Claude Tag admin of your Claude organization can choose, orFull access, which only an Owner can choose, and then with limited access (see "Guests and Slack Connect," above). And Claude Tag is off by default wherever a Slack guest is present; see restricting guest channels(opens in new tab). - Never connect PHI-bearing systems: Claude Tag holds no credential of its own for an external system until an Owner (or, on Enterprise, a Claude Tag admin or a channel manager) adds a connection, so leave the EHR and clinical tools unconnected. Read each approved channel's
Claude’s accesstable to confirm the resolved set. Members' own claude.ai connectors are a separate path: once a member allows it, their connectors can serve their own requests in a channel, and each one, Slack included, reaches whatever that member's own account can. No organization setting turns personal connectors in channels off entirely, but a connector you block for your organization under Organization settings › Connectors stays blocked in channels too; count every connector you haven't blocked among the tools that must stay PHI-free. On an Enterprise plan, an Owner can require the requester to review every result before it posts (Require human review of every message, in the Personal connectors settings on the Claude Tag admin page); that limits what reaches the channel, not what Claude Tag reads. See per-channel access(opens in new tab) and personal connectors in channels(opens in new tab). - Review what accumulates: an Owner can open, edit, or delete each workspace's and channel's memory files. The Activity page lists scheduled work, and actions in connected tools land in those tools' own logs under Claude Tag's service accounts (work done with a member's personal connectors is recorded under that member's name instead; section 7). Published artifacts are pages hosted on claude.ai, so anything that reaches one is held by Anthropic until the channel's scope is removed or your organization's retention rules for shared artifacts delete it. See audit and review(opens in new tab).
5. What your members will do, and what you control
Claude Tag is an ambient, multiplayer presence: one Claude per channel, shared by everyone in it. Wherever Claude Tag is on, a mention guarantees a reply; it isn't required for one.
What it can see follows the same shape: it reads the channels it has been added to, it can keyword-search public channels across the workspace (the same search any member has, though it can't search from a channel with guests or from a Slack Connect channel; section 4), and it can't read private channels it isn't in. The exception is a member's own request: once they allow it, their own connectors, Slack included, reach whatever their account can (section 4).
When it replies on its own
| Where the message is | Does Claude Tag reply without a mention? |
|---|---|
| A one-to-one direct message | Yes, where DMs are enabled. |
| A thread it's already in | Yes, until someone quiets the thread. |
| A channel, top-level | Sometimes, when it judges it can answer the question or pick up the task. |
| A group DM that includes Claude, top-level | Sometimes, as in a channel. |
With Claude Tag enabled for your organization (section 4), four settings decide whether one-to-one DMs work, and all four must allow it:
| One-to-one DMs work only if | Where that lives |
|---|---|
Allow direct messages is on | The Claude Tag page (section 4) |
| The person has connected a Claude account, or, in a workspace where Claude Tag is on, is a full workspace member (not a Slack guest) still within the limited time your organization pays for | The identity model (section 4); the limited time is in section 6 |
Who can tag Claude includes them | The Claude Tag page (section 4); the setting applies to DMs too |
| Their home workspace is paired (Enterprise Grid only) | Pairing, step 1 (section 3) |
Group DMs follow the same Allow direct messages toggle and Who can tag Claude setting, and they stop wherever Claude Tag is switched off for the workspace; no setting covers group DMs alone. Claude Tag doesn't answer a group DM that includes someone from another company through Slack Connect, one in a workspace still set to Legacy, or, on Enterprise Grid, one whose members share no workspace. Outside Enterprise Grid, a group DM with a Slack guest in it follows the guest setting, so under the default, Restrict, Claude Tag posts its guest notice instead. See group DMs(opens in new tab).
Quieting a channel
The volume knob lives where the noise is heard. Anyone in the channel can turn it by telling Claude Tag there; a channel member in your Claude organization can also change How Claude participates on the channel's Configure page, and an Owner or a Claude Tag admin can change it on the channel's page in Organization settings. Either way it applies to everyone's threads there. With Channel member edits set to Block, Claude Tag declines to change it when anyone asks in Slack, and channel members can't change it on the Configure page; a channel manager you've assigned can still change it there.
Quiet one noisy thread by saying so in that thread, and remove Claude Tag entirely with /remove @Claude. The exact prompts to paste are in Control when Claude Tag responds(opens in new tab).
Claude Tag also understands a short list of commands, sent as @Claude followed by the exact command word: !mute and !unmute quiet a thread or undo it (muting is per thread by design), !restart resets a stuck or wrong-context session, !configure returns the link to this channel's Configure page, and !status asks whether Claude Tag is still working, with an answer only you can see. The full list (including !fork, !help, !feedback, and !scheduled), with each command's exact syntax, is in Commands Claude Tag understands(opens in new tab).
Two behaviors surprise people before they read the docs: reacting 👎 to one of Claude Tag's replies mutes that thread (a mention that carries a request brings it back), and when a lot of messages pile up in a channel since Claude Tag last posted there, it stops reading that channel and unprompted replies stop with it; it doesn't announce this, and a mention starts it reading again.
The hard boundaries
How Claude participates and the muting commands are guidance Claude Tag follows, and there is no organization-wide mention-only setting. If your security team wants an enforced boundary, use one of these:
| Enforced control | What it stops |
|---|---|
| The spend limit | New work in a channel once either limit is reached (section 6) |
The Who can tag Claude setting | Who can use Claude Tag at all (section 4) |
| A connector your organization blocks under Organization settings › Connectors | That connector, when a member's own connectors serve their request in a channel (section 4, For companies that handle PHI) |
Enable Claude Tag, at the top of the Claude Tag admin page (Enable Claude Tag for your organization on the earlier admin page), turned off | Everything, direct messages included |
A scope's enable switch (Enable Claude Tag in this workspace or Enable Claude Tag in this channel), turned off | That workspace or channel; a scope beneath it with its own On setting stays on until set back to Inherit (section 4) |
Channel members shape their own channel
Every Claude reply in Slack ends with a footer, and outside Grid-shared channels its Configure link opens a page for that channel. Anyone in the channel who is also in your Claude organization can adjust how Claude Tag behaves there.
The page's two levers are the How Claude participates choice and Channel instructions: standing guidance read in every session there, which outranks channel memory. Instructions cover tone, scope, what to route to a human, and what never to touch. A pilot channel's might read:
Keep answers short and cite the dashboard you used. Only take on reporting questions for this team. Route anything about customer contracts to a human. Never touch production configs.
The rest of the page shows the channel's connections and allowed domains read-only, lets members add plugins, and lists the channel's routines; the tab-by-tab tour is in Configure Claude for a channel(opens in new tab).
If you set Channel member edits to Block, the whole page goes read-only for members, the How Claude participates choice included; a channel manager you've assigned can still edit the instructions and the default model, and change How Claude participates.
Memory: who can see it, and how you review it
Claude Tag records memories as it works (What Claude Tag remembers(opens in new tab) has the mechanics), and where a memory lands depends on the channel it was made in.
Memory files and transcripts are separate records: deleting a memory file doesn't delete transcripts, and changing a channel between public and private doesn't move what's already saved. Deleting stored data happens at the workspace or channel level (section 4).
Who can see a memory follows two rules:
- Public channels can add to the shared workspace memory: a note Claude Tag saves there from one public channel is available when someone asks in another, by design. If that's not what a team wants, that work belongs in a private channel.
- A private channel reads the shared workspace memory but writes only to its own store: nothing Claude Tag learns in a private channel leaks into the shared pool.
Direct messages and other workspaces stay separate in both cases.
From the ⋯ menu on a workspace's or channel's page, an Owner can open View memory files to read, edit, or delete the store, and anyone in the channel can curate memory just by asking Claude Tag what it remembers (see checking and correcting memory(opens in new tab)).
6. Cost aligns with the work Claude Tag does
Channel work and group DM work bill to your organization's usage balance, and a spend limit caps how much of that balance Claude Tag can draw each month. One-to-one direct messages from someone who has connected a Claude account are the exception: they bill to that user's own seat, like the rest of their claude.ai usage.
Someone in the workspace who hasn't connected a Claude account, other than a Slack guest, can DM Claude Tag one-to-one on your organization's balance for a limited time. That ends at whichever comes first: 7 days from their first such DM (or from starting the daily briefs Claude Tag offers them), $50 of usage (or your default limit for channels, if that's lower), or 50 sessions. After that, Claude Tag asks them to connect an account. The usage counts toward the organization-wide limit but doesn't show in the per-channel breakdown. Turning off Allow direct messages, limiting Who can tag Claude to your organization, or switching Claude Tag off for the workspace stops these DMs; see direct messages from members without a Claude account(opens in new tab).
Where the limits live
The money lives on the Usage page, not on the Claude Tag settings page, and that is easy to miss. It holds:
- The organization-wide limit for the month
- The default limit for channels without their own
- One row per channel with its spend against its own limit or the default; a channel whose limit you've set to none shows
No spend limitand no usage bar, because only the organization-wide limit applies there
Channel spend counts toward two limits at once, the organization-wide limit and each channel's own, and Claude Tag declines new work in a channel when either is reached. Group DM work counts the same way, with your default limit for channels applying to each group DM.
Limits are enforced at list price and reset each month; for the fine print (negotiated discounts apply on your invoice, and promotional-credit usage shows here as $0.00, so read the List price column on the Analytics page instead), see Set a spend limit(opens in new tab).
The console shown is an illustration of a fictional company; all names and numbers are invented.
What happens at a limit, and how spend is attributed
- Claude Tag declines work that would cross a limit: it tells the requester in the thread. They can ask an Owner to raise the limit or add to the usage balance. A separate throughput limit can also pause work; the reply names a short wait, and raising the spend limit doesn't clear it. See rate limits versus the spend limit(opens in new tab).
- Spend is shown per channel, not per user: on an Enterprise plan you can also pull per-user rows from the Analytics API's cost endpoint grouped by
claude_tag_user_id; see attributing costs to users(opens in new tab) in the docs for how work maps to people. Structure channels so each maps to a team, and the per-channel breakdown reads as your per-team report, with per-channel limits acting as team budgets.
Lowering spend in a high-volume channel
A channel where Claude Tag follows every message uses more of the budget than a mention-only channel, because it starts more working sessions on its own (reading the channel itself isn't billed). Where volume is high and value is low, setting How Claude participates to Only when @-mentioned is your first lever, before the limit.
7. Review what Claude Tag has done
The Activity page (under Claude Tag in Organization settings) is the organization-wide view of:
- Scheduled work
- Memory files
- An hourly export of the network calls Claude Tag made through Agent Proxy
The page opens for Owners, not the built-in Admin role. The docs' Review what Claude Tag has done(opens in new tab) page details each tab.
Where each task is recorded
The Activity page does not log every task and who asked for it. That record lives in several places, including:
- The Slack thread: Claude Tag works in the open. The plan, progress, and the result are in the thread, visible to anyone in the channel. For a task that used a member's personal connectors, the thread has the result Claude posted, and the detailed work lives in a session only that member can open.
- The work itself: posts come from the Claude app; commits and pull requests show the Claude GitHub App and link back to the Slack thread. Who can open a published artifact follows access to the source channel, with no share setting to change; see artifact visibility(opens in new tab) in the security and data handling docs.
- Each system's own log: because you provisioned the service accounts, what Claude Tag does through a connection shows up in that tool's own audit log the same way any user's actions do, under the account your security team already watches. Work done with a member's personal connectors is recorded under that member's name instead.
- Your Claude organization's audit log (admin changes, not tasks): read through the Compliance API, it records workspace disconnects, scope removals, and what channel managers change.
8. Rollout: widen in rings, each one earns the next
Nothing here is a big-bang install. The organization ceiling is set once; everything after is a channel at a time, at the pace teams pull it. Ring one is a single pilot channel your own admin team lives in; you'll notice every quirk because you're in the room. Ring two is one team with real work in their channel and their own instructions. Ring three is everyone who asks, and by then budgets and habits are boring, which is the goal.
Day one: complete this checklist in order.
- Pair the workspace: pairing covers the whole workspace, so once you've launched (item 3), limit Claude Tag to the pilot channel(opens in new tab). Where those steps say "Respond in all channels," use the Slack page's
Enable Claude Tag in Slackswitch. If the text under that switch says "Off: Claude stops responding in channels," you can't limit Claude Tag this way, so use blocked channel patterns(opens in new tab) to keep it out of specific channels. - Connect GitHub and the other tools: create Claude Tag's own account in each tool it will use.
- Fund usage and set limits: buy usage credits during setup (organizations that don't see that step set the monthly limit at launch instead), launch, then set a limit on the pilot channel from the Usage page, plus the organization spend limit if you didn't set it at launch.
- Decide who may use Claude Tag at all: the
Who can tag Clauderow on the Claude Tag page. - Bind the pilot channel's access: keep elevated credentials on private-channel scopes.
- Write the pilot channel's instructions on day one: tone, scope, what routes to a human, what never to touch; and set
How Claude participatestoOnly when @-mentionedif it should stay quiet unless tagged. - Run one test task: ask Claude Tag to file a ticket or create a draft document in a connected tool, and confirm the action appears in that tool's own audit log under Claude Tag's account.
Watch the first week: check the Usage page for spend by channel, the Activity page for what's scheduled, or just ask Claude Tag in the channel what it's been working on. Then stop watching. Widen to ring two only after all of the above is dull.
The Claude Tag docs' after setup(opens in new tab) guidance covers the same pattern in more depth, and verifying your setup(opens in new tab) has the first-task checks.
If you're adding Claude Tag to a Claude Enterprise rollout, the lesson When a new product arrives(opens in new tab) runs Claude Tag through three questions: who gets it, what it carries, and whether it moves risk.
9. FAQ
Where do I see every channel Claude Tag is working in?
The Channels tab under Claude’s access (section 4) is the roster: every channel Claude Tag has been added to appears there automatically, whether it has spent anything or not. Spend by channel and per-channel limits live on the Usage page, and the Analytics page shows spend by channel read-only, including promotional-credit usage that the Usage page reports as $0.00 (section 6 also has the reseller note).
Can I make it mention-only across the whole organization?
Not organization-wide; the setting is per channel. Set How Claude participates to Only when @-mentioned on the channel's General tab in Organization settings, on the channel's Configure page, or just by telling Claude Tag in the channel (with Channel member edits set to Block, neither of the last two works for channel members, though a channel manager can still use the Configure page), and it holds for everyone there; see controlling when Claude Tag responds(opens in new tab). If you need a hard organization-wide boundary instead, use the enforced controls listed under "The hard boundaries" in section 5.
Whose permissions does Claude Tag use?
Its own service accounts in channels and group DMs. In one-to-one direct messages, the asker's own claude.ai account; someone who hasn't connected one gets Claude Tag's own accounts for a limited time (section 6). In a channel or group DM, the asker's own connectors can also serve their own request after they allow it, recorded under their name. Section 4 has the identity model.
Can I block Claude Tag from a channel before someone invites it?
Yes: a Blocked channel pattern (the Advanced settings in section 4) keeps it out of matching channels even if someone invites it, and one channel's own Enable Claude Tag in this channel switch does the same for that channel. To confine it to chosen channels instead, see limiting Claude Tag to specific channels(opens in new tab) in the docs (on a Team plan, blocked channel patterns are the fence).
Can I read or delete what it remembers?
Yes. An Owner can open a workspace's or channel's memory files from the ⋯ menu on its page, and can edit or delete them. Anyone in a channel can also ask Claude Tag what it remembers and tell it to update or forget an entry.
Can I cap spend per user, or bill back by user?
Caps, no: limits are per organization and per channel, and channel and group DM work bill to the organization balance. (One-to-one DMs from people who haven't connected a Claude account have a built-in per-person limit; section 6.) Bill-back, yes on Enterprise, through the Analytics API's cost endpoint (section 6; the how is in attributing costs to users(opens in new tab)).
Not answered here? The full list of controls that aren't available(opens in new tab) (third-party deployment, renaming the app, per-user caps, session-length enforcement, and more) is in the docs, alongside the glossary(opens in new tab).
For the authoritative reference on every step, see the Claude Tag documentation(opens in new tab). For account and billing questions, the Claude Help Center(opens in new tab) is the support channel.