Loading

Choose between a cloud session and Remote Control for a long task

Decide whether your long Claude Code task runs locally or in the cloud, so it can keep going while you're away.

10 minClaude Code

A long Claude Code task often outlasts the time you have at your desk. Say Claude is an hour into a refactor in your terminal when you have to leave. The work isn't finished, and Claude may still need a decision from you before it can go on.

Remote Control and a cloud session are two ways to keep that work moving while you're away. With Remote Control, the session keeps running on your machine and you steer it from your phone or a browser. A cloud session runs on cloud infrastructure instead of on your machine. Which one fits depends on the task, and a few questions about the task settle it.

A long task that has to outlive your local session

In a local session, everything happens in one terminal. Claude runs there, on your machine, and you read its progress and answer its questions there too. A long task, such as a refactor across dozens of files, can run for hours, and you can't sit at that terminal the whole time.

For a task like that to finish, the work has to keep running after you walk away. You also need a way to check on it and answer Claude from somewhere else. Remote Control and a cloud session both let you check in from your phone or a browser. They differ in where the work runs, and that decides what Claude can reach while you're away.

What you get out of Claude depends mostly on what you put in front of it. On a short task, you notice a missing file or tool right away and supply it. On a long task, Claude works for hours with whatever it can reach. So before you work on the prompt's wording, ask what Claude will need for the task and where those things live.

What each one gives you, and where it stops

The key difference is where the session runs. With Remote Control, Claude keeps running locally the entire time, and the web and mobile interfaces are a window into that local session. With a cloud session, the work runs in a cloud VM that starts from a fresh clone of your repository.

To picture the difference, imagine a colleague who takes over your work for the evening. With Remote Control, they sit at your desk while you phone in. They can open every drawer, but they stop if the office closes. With a cloud session, they work in another office that stays open, with only the folder you sent.

Two panels with the same layout. In both, you steer from a phone or browser. Remote Control: Claude runs on your machine and can reach your filesystem, MCP servers, and tools. Your computer has to stay on. Cloud session: Claude runs in a cloud VM that starts from a fresh clone of your repository on GitHub. What's only on your machine isn't available there. It keeps running after you close your laptop.

With Remote Control, Claude runs on your machine and can reach your local environment. A cloud session runs in a cloud VM that starts from a fresh clone of your repository.

What you get from each one

Where the session runs decides what Claude can reach and what happens when you close your laptop.

Remote ControlCloud session
What Claude can reachYour full local environment. Your filesystem, MCP servers, tools, and project configuration all stay available.Anything you've pushed to the repo, including the repo's CLAUDE.md.
When your laptop sleeps or closesClaude Code reconnects automatically when your machine comes back online.The session keeps running, and you can check on it or steer it from any device.
Best forYou're in the middle of local work and want to keep going from another device.You want to start a task without any local setup, work on a repo you don't have cloned, or run multiple tasks in parallel.

Where each one stops

Each one keeps working only while certain conditions hold.

Remote ControlCloud session
What it depends onYour computer has to stay on, and the claude process has to keep running.GitHub. Repository cloning in Anthropic-hosted environments and pull request creation both require it.
What stops itIf you close the terminal or stop the claude process, the session goes offline.It stops after a period of inactivity, and its VM is reclaimed. Reopening it restores your conversation history, but background work that was still running is gone.
Who can use itPro, Max, Ultra, Team, and Enterprise plans. API keys aren't supported. On Team and Enterprise, an Owner must first enable the Remote Control toggle in Claude Code admin settings.Pro, Max, Ultra, and Team plans, and Enterprise users with premium seats or Chat + Claude Code seats.

The cloud session has one more limit, which comes from the fresh clone. Whatever lives only on your machine stays behind. Look for these before you pick a cloud session:

  • Uncommitted changes and local commits you haven't pushed. From the terminal, the cloud VM clones your current directory's GitHub remote at your current branch. It doesn't copy your local checkout, so push first. If the repository has no git remote, or the Claude GitHub App isn't installed on it, Claude Code uploads your local repository instead.
  • MCP servers you added at local or user scope, which are saved in ~/.claude.json on your machine.
  • An interactive sign-in such as AWS SSO. It requires a browser-based login that can't run in a cloud session.
  • Services the cloud VM isn't allowed to call. Network access is limited by default.

To close a gap, push your commits and commit your own configuration to the repo. The full list of what carries over from your setup covers the rest.

A few questions that decide it

Ask these questions about your task, then pick the option your yeses point to.

  1. Is the work already under way in a terminal session? A yes points to Remote Control. Run /remote-control in that session to continue it from your phone or a browser. From the terminal, you can't push an existing session to the cloud.

  2. Does the task need something that exists only on your machine? A yes points to Remote Control, where your full local environment stays available.

  3. Will you have to close or shut down your computer before the task is done? A yes points to a cloud session, which keeps running after you close your laptop.

  4. Do you want several tasks at once, or a task on a repo you haven't cloned? A yes points to a cloud session. It needs no local setup, and you can run multiple tasks in parallel.

If a task needs something on your machine and your machine can't stay on, neither option fits yet. If what it needs is code or configuration, push it to the repo and use a cloud session. If it's a database on your laptop or an interactive sign-in, find a way to leave the computer on.

If the work is under way in a terminal and your computer has to close, push what's done. Then start a new cloud session and describe what's left.

Check your pick before you leave

Test the pick against whatever would stop it. For Remote Control, make sure the computer will stay on, then open the session in the Code tab of the Claude app. For a cloud session, run git status and push what the task needs before you start the session with claude --cloud followed by a description of the task.

Pick for these tasks

For each long task below, find the sentence that decides between Remote Control and a cloud session, then pick the option it points to. After you pick, you'll see the deciding sentence and the option that fits, with the reason.

The deciding sentence states a fact that one of the questions above asks about. A sentence that's true with either option decides nothing. For example, you can steer the work from your phone either way.

Loading

What to remember

Remote Control keeps the work on your machine, and a cloud session runs it in a cloud VM from a fresh clone of your repository.

Pick Remote Control when the work is already under way on your machine, or when it needs something only your machine has. Your computer has to stay on, and the claude process has to keep running.

Pick a cloud session when everything the task needs is in your GitHub repository and your computer can't stay on. It also fits when you want several tasks at once, or a task on a repo you haven't cloned.

Before you leave any long task running, list what Claude will need for it and check where each thing lives. Do the same for any work you hand to Claude and won't be watching.

To set one up, follow the Remote Control guide or the cloud session quickstart.

Each person below made a choice for a long task. Say what happens next.

Quick check

Priya's last three commits are on her laptop, and she hasn't pushed them to her GitHub repo, which has the Claude GitHub App installed. She wants Claude to write tests for that work while she's at a conference. She starts a cloud session from her terminal and shuts the laptop. What will she run into?

Quick check

Claude is drafting release notes from 300 merged pull requests, in a terminal on Sam's desktop computer. Sam turns on Remote Control. Before he leaves, he quits the terminal app and leaves the computer on. On the train, he opens the Claude app to check on the work. What will he find?

Quick check

Nina's cloud session started a long test run in the background. Then the session stopped after a period of inactivity, with the test run still going. Later, Nina reopens the session. What will she find?