Loading

Collaborate on artifacts in Claude

Create and share artifacts in Claude so your team can edit docs, trackers, and dashboards together, right from a chat.

3 minClaude
Loading

Collaborate on artifacts in Claude · 3 min

Create a doc with Claude and anyone you share it with can make changes, and ask Claude to make updates right from the comments. No more downloading, sharing, editing, and sending back. You can now work together, seeing each other's comments and changes as they happen, right in Claude.

In Claude, you can create and share artifacts like documents, slide decks, designs, animations, and even dashboards that update on their own, right from a chat. Tell Claude what you need. Something like, “Here are my notes for next week.” “Add them to a doc my team can edit.” “Include what's due, who owns what, and flag anything that carried over from last week.”

Add connectors like Slack and Google Drive, and Claude can fill in the gaps.

From there, Claude creates a doc right next to your conversation. Once the doc is ready to share, you can add teammates from your organization, and choose how much access each person has, from viewing and commenting to updating and editing the doc. Anyone you add will be able to see who else is active, and see comments and changes from others.

You can even create additional artifacts right from the same conversation. Let's ask Claude to “Build a tracker from this doc with checkboxes for each priority.” “Make sure the check marks update and save so the whole team sees the same list, even after closing.”

From there, you can continue making changes to the tracker and how it works. Tell Claude, “Add color-coded status labels to any task that's slipping or overdue.”

When the new artifact is ready to share, add your teammates. By default, anyone you add starts as a commenter. If you want to give someone access to enter information or check off tasks without being able to make changes to the tracker itself, you can make them a contributor. You can also share links to view and edit an artifact directly on its own webpage.

When someone leaves a comment, you can ask Claude to make the updates. Claude can make changes to both the content and things like the style, leaving the actual content and statuses untouched.

Go to the artifacts tab to start from a template and to access all the artifacts you've made, and that have been shared with you. You can always go back to a shared artifact later, and ask Claude things like, “What did the team get done this week?” And Claude will give you a summary.

This walkthrough shows how to set access levels for each teammate, from viewer to editor, and how commenter and contributor roles work on shared trackers. When someone leaves a comment, ask Claude to make the update for you, whether it's content or styling.

What you can make and share depends on your plan. See What your plan includes.