What artifacts are
Ask Claude for a document, a slide deck, a design, a spreadsheet, a whiteboard, a dashboard, or an animation, and the result opens in a panel beside your conversation. The work Claude builds this way, and keeps open alongside your chat, is an artifact. Each artifact also has its own page and link, so you can share and collaborate with your team directly in Claude.
Not everything Claude makes beside the chat is an artifact. Claude can also build a file for you to download, or export to other places like PowerPoint or Google Docs. An artifact has a page you can share and edit with teammates right in Claude.
Ask Claude for an artifact
You can specify which kind you want, or describe the work and Claude picks what fits the task. When your work fits none of those kinds, like a quiz or a planner, Claude builds a custom artifact for it. If Claude makes the wrong one, say which you wanted, for instance "make this a Claude Slides deck" or "give me this as a file for PowerPoint."
Claude Whiteboards isn't one of the tabs above, but you can ask for a whiteboard the same way, for example "Start a whiteboard to plan our product launch." For more on each kind, see the Help Center(opens in new tab). To check which kinds your plan has, see What your plan includes.
Build from the conversation
Starting right in the chat where you work, Claude can build artifacts. It can use any information you provide, like your connectors or skills, or what's already in the conversation:
- The conversation itself, when you talk an idea through or brainstorm with Claude first: "Mock up a landing page for the idea we just worked out, in Claude Design, using our design system."
- Files you attach, like meeting notes, a report, or a photo of a whiteboard: "Make a six-slide Claude Slides deck from this report for my leadership team."
- Tools you have connected(opens in new tab), like your drive, calendar, or team chat: "Pull this quarter's numbers from [the tool] into a one-page update for my team, as a Claude Doc."
- Numbers that keep changing: A doc shows the numbers as they were when Claude pulled them, and you can ask again for the latest. For numbers that stay current, ask for a dashboard or custom artifact that reads from your connected tools: "Build a dashboard of this quarter's revenue by region from [the tool]."
Get a better first version
Claude does a better job with more information and context about your work. A few ways to give it that:
- Name the audience and the purpose: "This is for my leadership team, who will use it to set next quarter's budget."
- Show an example: Attach a deck, doc, or screenshot you like and say what to take from it: "Match the structure of this deck, not its colors."
- Use your design system: Once your organization has set up its colors, type, and components in Claude, decks and designs come out on brand.
- Teach Claude your taste once: Put your house style (tone, layout habits, words to avoid) in a skill, so you don't have to repeat it. Save your process for making artifacts explains how.
Edit it yourself or ask Claude
You and Claude work on the same artifact. Change it yourself or ask Claude to, at any point, and pick the way that fits the size of the change.
- A small fix, like a word or a number: In a deck, doc, or design, click into it and type, drag, or resize. In an animation, open Tweaks to retype the on-screen text. It saves as you go. In a sheet, click a cell and type. In a dashboard, turn on editing, retype a title or caption, and save. On a whiteboard, rearrange what's there.
- A change to one part: Click Comment, click the spot, write the request, and keep Send to Claude checked. In a doc, select the text, add a comment, and mention @Claude.
- A change to the whole thing: Ask in the conversation, for example "Cut this to five slides" or "Restyle this in our design system."
To change a custom artifact or a dashboard's charts and numbers, ask in the conversation, or leave a comment with Send to Claude checked. If you've edited a deck or design by hand, say what to keep when you ask Claude for a rework.
Once you have one artifact, build the next from it without explaining the work again, for example "Turn this Claude Doc into a six-slide deck."
Share, collaborate, and export
You can share an artifact and edit it directly with your team, on a page that Claude hosts. Everyone opens the same page and sees the artifact and its comments, not your conversation with Claude. In a doc, deck, design, sheet, or whiteboard, people with edit access can work at the same time and see each other's changes as they happen. Claude keeps working on it too, whenever you or a teammate with edit access asks for a change.
Other people can't open an artifact until you share it. To share, click Share at the top right of the artifact and choose what each person can do. People you invite need a Claude account. For every sharing setting and the options on each plan, see Share artifacts(opens in new tab) in the Help Center.
On Team and Enterprise plans, you can also share with everyone in your organization. Anyone there can then open the artifact, even people you didn't send the link to, so check what's in it first. If only a few people should see it, share it with just those people.
An artifact shared with everyone may also show on Explore(opens in new tab) (in beta), a page on the web and in the desktop app where coworkers browse shared artifacts. To keep yours off that page, turn off Show on Explore in Share. Coworkers then need the link to find it.
When the work has to leave Claude, export a file in the format the destination needs, like PowerPoint or Google Slides for a deck, Word or Google Docs for a doc, Excel or CSV for a sheet, PNG for a whiteboard, or MP4 for an animation. Open Share or the artifact's title menu and choose Export.
What your plan includes
- Every plan, including Free: you can ask for an artifact and make Claude Docs, Slides, and Design.
- Paid plans (Pro, Max, Ultra, Team, Enterprise): Claude Sheets (in beta) for spreadsheets, Claude Whiteboards (in beta) for shared boards, Claude Data for dashboards, saving entries in an artifact, and connecting an artifact to your tools.
- Team and Enterprise: Claude Motion (in beta). An owner of your organization decides which kinds you can use(opens in new tab) and whether you can share outside it.
For the details on each plan, see What are artifacts and how do I use them(opens in new tab) in the Help Center.
See everything you've made in one place
Everything you make is saved on the Artifacts page in the sidebar, wherever you started it, so you can open each one again from any device. You can start an artifact on the web, in the desktop app, in the mobile app, or in Claude Code, and you can edit a doc, deck, or design in the mobile app. From the Artifacts page you can also start a new one by picking the kind you want under Make something new.
Save your process for making artifacts
Using skills(opens in new tab), you can save your format and your checks once, and Claude follows them each time you ask for that work. A skill is a set of instructions for one kind of work, like the Monday status deck or the monthly board update.
To make one, describe your process in a conversation, and Claude writes the skill. Say where the notes or numbers come from, the kind of artifact you want, who reads it, and what you'd check before sending it. For example: "Make a skill for my Monday status deck. Pull last week's updates from [the tool], make a five-slide Claude Slides deck for the team leads, and check each number against its source before you finish."
Where to go next
Start with work you have due this week: ask Claude for a first version, then share it with a teammate.
For more detail, see:
- Decks: Making slides and presentations with Claude(opens in new tab)
- Prototypes: Using Claude for prototypes and UX(opens in new tab)
- Decks and designs that match your brand: Setting up a design system in Claude(opens in new tab)
- Quizzes, planners, and other custom artifacts: Build and share tools in Claude with custom artifacts(opens in new tab)