A design system teaches Claude your brand. Once it's set up and shared with your organization, the decks, designs and prototypes your team makes with Claude can start from your colors, type and components.
1. What a design system is
A design system is a company's design decisions, written down once, in a form both people and software can reuse. In Claude, it has these main parts:
2. What changes when Claude has your design system
Claude can make a good deck or screen from a prompt with no setup. But it hasn't seen your brand, so it uses its own defaults, and the result doesn't look like your company.
With your design system, Claude uses your colors and type, and your team's real components if the design system includes them.
Claude uses your design system when it makes decks, designs and prototypes. Your colors, type styles and fonts apply to all of them, and designs and prototypes can also use your real components. To see which component Claude used in a design, select that part of the design. Its outline is a different color, and the Layers list shows its name.
3. Before you start
- Design systems are in beta on Pro, Max, Ultra, Team, and Enterprise plans. They aren't available on the Free plan.
- On Team and Enterprise plans, owners control the Design systems template(opens in new tab) under Organization settings > Artifacts. On Enterprise it starts switched off. If you don't see Design system in the places described below, that setting is the first thing to check.
- Anyone with access can create a design system, use it, and share it with specific people. Sharing one with the whole organization, or making it the default, takes an owner of your organization (section 7).
- If your team already has a design system in standalone Claude Design (claude.ai/design), you can bring it over instead of rebuilding it. See Migrate from standalone Claude Design below.
4. Create a design system
Start a new one
You can start a design system from the message box in any conversation, or from Settings.
From the message box: open the + menu, choose Design system, then New design system. You'll get two choices:
- Using Claude opens an empty design system beside a new conversation, where you can upload brand files, pull from your connected tools, or describe the brand.
- Using Claude Code is for a design system that already exists in a code repository. Claude Code reads your repo's tokens and components.
From Settings: Settings > Design systems lists the design systems you can use and has a New design system button.
A design system is itself an artifact. It's a page you can open, edit and share, and it appears on the Artifacts page with the rest of your work.
Pick a way to fill it in
A new design system opens as an empty page with the question Not sure where to start? and a card for each way to fill it in. Choose a card, and Claude starts in the conversation beside the page. With Upload brand files, you add your files first and then choose Create design system.
Sync from GitHub
Use this when your colors, type and components already exist in code. Claude asks which repository to read and what you want brought in. It reads the code, fills in the page, and is designed to leave your repository unchanged.
- Colors, type styles, spacing, corner radii, fonts, logos and docs are imported.
- Components are your choice. Claude lists the components it found and asks which to include. To bring them in, Claude has to run your project's build, so it asks you first.
- Tell Claude which folder has the interface code, so it has less to read than the whole repository.
- You can sync again later. Changed values update, new ones are added, and your usage notes, overview text, fonts and assets stay. If the code no longer defines a token, Claude lists it and asks before removing it.
Build from connectors
Use this when your brand is kept in a design tool, a shared drive or a wiki that you've connected to Claude. Claude checks which of your connectors has brand or design work in it, tells you which it found, and offers to build from it.
If you have nothing connected, Claude asks a few short questions about your brand and drafts from your answers.
Upload brand files
Use this when your brand is kept in files, such as logos, fonts, a guidelines PDF, a token file, or a few finished slides or screens. Claude reads the files you add and writes a first draft of the design system from them.
- Files that show your brand in use, such as finished decks and product screenshots, give Claude more to work from than a guidelines PDF alone.
- The first draft is deliberately small. Claude then asks whether that's enough or whether to take it further.
- Claude is designed to ask before it fills in a value your files don't show.
Migrate from standalone Claude Design
If your team built design systems in standalone Claude Design (claude.ai/design), you can bring them into Claude instead of rebuilding them. Until they're migrated, they carry a Standalone tag in Settings > Design systems, and Claude can't use them in conversations.
One migration covers your whole organization, so one person does it for everyone, and that person doesn't need to be an owner. It starts from the Artifacts page. The originals don't change.
Each migrated design system has one step left. The owner of the design system opens it, selects Finish the migration and sends the request to Claude. If a message says the request was copied, paste it into a conversation with Claude and send it. Claude then reorganizes the files so you can preview each section and edit it on the page. Until then, you can still ask Claude to make changes.
The standalone version is closing. For the date, what gets shared, and what to do when a design system can't be migrated, see the Help Center article on migrating(opens in new tab).
5. Look through the page, and leave notes for Claude
The design system's page is where your team reviews and edits it, and where you leave usage notes that tell Claude how to use it.
The page
You can edit the overview text, token values, notes, fonts and assets right on the page. To add a theme or change a component's code, ask Claude in the conversation beside the page.
Usage notes
As you review your design system, you can leave usage notes for Claude. A note tells Claude how to use a color, a type style or a component, and when not to. Claude reads a component's note before it builds with that component.
6. How Claude uses it when it builds
For each request, Claude reads the overview first, then only the parts of your design system that the task needs.
If your organization has a default design system, Claude uses it without asking. If it has design systems but no default, Claude asks which one to use.
7. Share it with your organization
At first, only you can use a new design system. You can share it with specific people, and an owner of your organization can share it with everyone and make it the default.
Step by step
- Try it yourself first: your design system is in your + > Design system menu as soon as it has content saved in it. Ask for an ordinary deck, and say nothing about the brand. If the deck looks like your company, the design system is working.
- Share it with the people who should review it: select Share at the top of the design system's page and invite them. It appears in their + > Design system menu under Shared with you. Give edit access to anyone who should be able to change it.
- Have an owner of your organization share it with everyone: first invite them from Share and give them Owner access. In Share, they then set the audience to Anyone at [your organization] and confirm. After that, the design system is in every teammate's menu.
- Make it the default, if you want one: once it's shared with everyone, an owner of your organization turns on Default design system in Share, or chooses Set as default next to it in Settings > Design systems. There is one default per organization, and setting a new one replaces the old.
See all your design systems in one place
Settings > Design systems lists your own design systems, the ones shared with you and the ones shared with your organization. Manage design systems, at the foot of the + > Design system menu, opens the same page.
- The Usable by column says who can use each one, and the default carries a Default badge.
- Design systems still in standalone Claude Design carry a Standalone tag.
- You can open, share, rename or delete your own from the row menu.
Owners of Team and Enterprise organizations also see every design system shared with the organization under Organization settings > Artifacts, and can set or remove the default there.
8. Use it day to day
What your teammates see
Once a design system is shared with everyone, it's in every teammate's + > Design system menu. Once it's the default, it's already selected when they start a deck or a design.
The default doesn't replace a design system you've already picked on the same device. To use none in a conversation, clear every checkbox, and the chip under the message box reads No design system.
Keeping it current
You can update your design system in a few ways:
- Small changes: edit the page. Values, overview text and notes save as you go.
- Larger changes: ask Claude in the conversation beside the page. This is how you add a theme or change a component.
- A design system that came from code: change the code, then sync from GitHub again. Your notes and page edits are kept.
- Decks and designs you've already made: each one keeps its own copy of the design system from when it was made. Ask Claude to update it.
Troubleshooting
| What you see | What to do |
|---|---|
| The result is close to your brand but not right | Give Claude more examples of your brand. Add finished decks or product screenshots, or sync from your code. Then tell Claude exactly what to change. |
| Claude keeps misusing one color or component | Write the rule in its usage note. |
| Claude didn't use your design system | Look at the chip under the message box. If it reads No design system, select your design system in + > Design system. If your organization has no default, ask an owner of your organization to set one. |
| Your fonts were replaced by other fonts | Upload the font files in the Typography section. Claude can't use a font that is named on the page but has no file. |
| Anyone at [your organization] or Default design system is grayed out in Share | Both are for owners of your organization. Share the design system with an owner, give them Owner access, and ask them to set it. |
| "This design system can't be the default yet" | An owner of your organization shares it with everyone first, then sets the default. |
| Design system isn't in the + menu | On Team and Enterprise plans, an owner turns the template on(opens in new tab) under Organization settings > Artifacts. On Enterprise, an owner may also have limited design systems to some groups(opens in new tab). On the Free plan, design systems aren't available. |
| A design system from claude.ai/design has a Standalone tag and isn't in the + menu | It hasn't been migrated yet. See Migrate from standalone Claude Design. |
| You can't find where to start the migration | Someone in your organization may have run it already. Check Settings > Design systems to see what came over. If design systems are off for your organization, an owner turns them on under Organization settings > Artifacts. The Help Center article on migrating(opens in new tab) covers the rest. |
More resources
- Making slides and presentations with Claude(opens in new tab) and Using Claude for prototypes and UX(opens in new tab) show the design system in use.
- Collaborate with your team in Claude artifacts(opens in new tab) for sharing and editing decks and designs.
- Visit the Help Center for more on design systems in Claude Design(opens in new tab) and migrating from standalone Claude Design(opens in new tab). Owners can find the settings for their organization in the Artifacts admin guide(opens in new tab).