Loading

Create and edit files with Claude to eliminate hours of busy work

Learn how Claude creates and edits files directly including spreadsheets, documents, presentations, and PDFs to eliminate manual work.

10 minClaude

Too often knowledge workers spend entire days wrestling with spreadsheets, formatting documents, and building presentations, squeezing the interesting part — spotting opportunities and crafting the narrative — into crunched windows of time.

Claude can create and work directly with your files, eliminating hours of manual busywork. This doesn't just save time; it brings Claude's analytical power straight into documents, spreadsheets, presentations, and PDFs.

This guide will explore what’s possible with file creation, to get you started and help you go further.

Loading

If you're using a Team or Enterprise plan, see Configuring network access for additional information about code execution and file creation security.

File creation offers a different way to work with Claude

Claude can create and work directly with the documents that drive your business and return them back to you for further edits. This means you can:

  • Build Excel models — Develop financial forecasts with working formulas, create budget trackers with automatic calculations, or analyze sales data.
  • Generate documents — Directly generate reports, memos, technical papers, and more. Then download or export to GDrive in one click.
  • Perform detailed analyses — Use Claude to analyze your data, build models and forecasts, and generate data visualizations
  • Craft PowerPoint presentations — Convert documents into slide format, organize research into presentations, or transform notes into decks. From there, you can edit directly to polish and finalize.
  • Fill PDF forms — ask Claude to fill PDF forms with your information; just give it context on how to answer, and watch it do the work.

If you don't name a file format, Claude may make the deck or document as an artifact instead. You edit an artifact in Claude and export it when you're done.

After you’re done iterating with Claude, just open the file in Drive or hit Download to finalize and share.

File preview of a TechCorp case study in Claude, with the cursor on the Google Drive icon beside the Download button.

How this saves you time

File creation combines AI’s ability to handle massive amounts of information with the tools we actually use to do our jobs. It’s like having an assistant that can:

  1. Combine data across multiple sources — Instead of manually combining information from different PDFs, websites, and spreadsheets
  2. Transform content between formats — Like turning a text document into slides, or a PDF into a spreadsheet, or organizing information
  3. Handle repetitive calculations or formulas — Rather than building the same financial model structure or data analysis framework from scratch each time
  4. Create multiple related documents — Building a report, presentation, and spreadsheet that all tell the same story with consistent data
  5. Standardize inconsistent information — Cleaning data with different formats, merging duplicate entries, or normalizing naming conventions

See file creation at work

Check out the examples below for a better sense of how you might work with Claude to accelerate your document analysis and creation.

1) Creating a report from survey data

Claude reads complex datasets and produces multiple coordinated outputs that tell a consistent story. Watch how a single CSV with hundreds of survey responses transforms into three deliverables: a PowerPoint presentation with key findings and visualizations, a detailed PDF report with executive summary and recommendations, and an Excel workbook with organized raw data and analysis tabs. Each file maintains professional formatting and opens directly in Office or Google Workspace.

Loading

2) Batch editing across multiple file types

Claude understands context when making edits across different document formats. This demo shows intelligent find-and-replace that knows when "Acme Inc." should stay formal in legal sections while becoming "Acme" elsewhere, converts "Customer Success" to "Customer Experience" except in job titles, and updates Euro prices to USD with proper calculations while preserving historical data. Your Word docs, PDFs, Excel sheets, and PowerPoints maintain their original formatting while getting updated in one pass.

Loading

3) Building a dynamic financial model

Claude can look up real market data and build it directly into working spreadsheet models. In this demo, a property owner trying to decide between listing a short term or long term rental gets both the research and the analysis in one go. Claude finds current rental rates, occupancy trends, and local regulations online, then creates a multi-sheet model that uses these real numbers in its calculations. When you change any input, all the formulas update automatically. You get a financial tool and analysis based on what's actually happening in the market right now.

Loading

4) Consolidate scattered inputs into spreadsheets

Claude combines information from different file types into native workbooks with live formulas and formatting. In this demo, meeting notes (text file) and an existing tracker (CSV) merge into a sophisticated multi-sheet Excel file. Open the output directly in Excel and everything remains fully editable—change any value and watch dependent calculations update, add new data that automatically inherits formatting rules, or expand the analysis with your own additions.

Loading

The power of Claude, working in your files

Simple file manipulation is just the beginning — the real power of file creation emerges when you start to combine Claude’s analytical and coding capabilities with the context of your work. This might look like:

  • Turn text into a PowerPoint — Claude can get your powerpoints started by summarizing your docs and translating them to slides. All you need to do is format and add the finishing touches.
  • Redline or edit documents — Claude can leave suggestions and comments on documents, so you can work with it like you would a real coworker. Taking feedback where you want it, and not where you don’t.
  • Generate LaTeX files — for your mathematical proofs, or technical documentation, all with proper formatting and equations
  • Create interesting visualizations — Claude can create a gif (like a visual graph of revenue growth based off your excel file) and implement it into your presentations
  • Watermark your materials — Claude can batch add images to a range of different file types, so you can upload your slides, and get watermarked versions back to send to your clients.
  • Graph with matplotlib — Try asking for something like: Plot monthly revenue for Q3 2024 using matplotlib. add a trend line and highlight the highest month.