Claude(opens in new tab) runs full tasks across your files and tools. Customizing it once means every task after that starts with your systems connected and your team's process already in place. For the quickstart, see Get started in three steps(opens in new tab).
Level 1: Your context and tools
Connectors
Connectors(opens in new tab) plug Claude into the systems where your work already is — Slack, Salesforce(opens in new tab), Microsoft 365, Jira, your company's internal tools — giving it the context to understand a task and the ability to act on it. With a connector enabled, Claude can read your data and write back: update a ticket, draft a reply, post to a channel, save a file.
Add a connector(opens in new tab) for each tool you want Claude to use. Authorize once; Claude can then use that tool in any conversation.
Instructions
Instructions are standing rules you write for how Claude should work — tone, formatting, which sources to check first, conventions to follow. You set them at two levels, and your organization may add a third:
1. Instructions for Claude apply to every task you run. To edit them, open Settings and search for instructions. If a separate field named Global instructions is also listed, use that one for Cowork tasks.
2. Project instructions apply only inside that Project, on top of the ones above. Edit them on the Project's(opens in new tab) page, under Instructions.
3. Organization instructions: On Team and Enterprise plans, an owner of your organization may also set org-wide guidance that applies across your conversations, tasks, and Code alongside your own instructions.
Instructions apply to every task — they're like the background rules Claude follows regardless of what you're working on. A Skill is for one specific kind of task, loads only when relevant, and can be shared with teammates. General rules go in Instructions; a repeatable process goes in a Skill.
Level 2: Capture your process
Skills
Skills(opens in new tab) are instruction files for Claude to complete specific tasks in a repeatable way. Use skills to encode your personal best practices — as well as your team's expertise — into a repeatable set of instructions.
To use a skill(opens in new tab), name it directly (/skill-name) or describe the task in plain language. Claude can recognize when a skill applies and load it.
You can also create a skill(opens in new tab) with Claude in a prompt. Run through a workflow the way you normally would. At the end of the work, ask Claude:
The built-in skill-creator captures the steps, templates, and source locations so the next run is one prompt. Create your first skill(opens in new tab).
Level 3: Bundle and share
Plugins
Plugins(opens in new tab) bundle skills and connectors so teammates have what they need to get started.
Example plugins
Anthropic publishes ready-made plugins for common roles, each pairing the connectors that role relies on with skills for its core workflows:
- Sales(opens in new tab) — HubSpot, Close, Clay, ZoomInfo, and Fireflies (plus Slack), with skills for account research, call prep, pipeline reviews, and competitive battle cards.
- Product(opens in new tab) — Atlassian (Jira and Confluence), Linear, Notion, and Slack, with skills for feedback clustering, PRD writing, sprint updates, and competitive teardowns.
- Legal(opens in new tab) — Box, Egnyte, DocuSign, Slack, and Atlassian, with skills for contract review, NDA triage, signature requests, and vendor checks.
- Operations(opens in new tab) — Jira, Asana, and Notion, with skills for vendor reviews, process documentation, change requests, and capacity planning.
Browse more plugins(opens in new tab), or ask Claude to bundle your own connectors and skills into a custom plugin to share with your team. Ask Claude to find plugins for your role(opens in new tab).
Where to go from here
Most people start with connectors and Instructions, write a skill after running the same task a few times, and share it once a teammate asks how to set theirs up the same way. Plugins are how your admin distributes the org's standard set across roles.
Once you're set up, additional features can take you further:
- Scheduled tasks run a prompt at a set time, with access to everything you've connected — so a Skill you've written can run every weekday at 9am without you starting it. Ask Claude in any conversation to set one up. More on scheduled tasks(opens in new tab).
- Artifacts are dashboards, trackers, and comparison views that stay in the sidebar between sessions. Open one any time and ask Claude to refresh it with current data from your connectors. More on artifacts(opens in new tab).
For more on working with Claude:
- Building plugins from scratch(opens in new tab) — when the ready-made plugins don't have what you need.