Loading

Delegating and scheduling tasks in Claude Cowork

Claude Cowork lets you delegate complete, multi-step work. You can work alongside Claude when you want to provide input, or let tasks run on a schedule while you focus on other priorities. This video shows how to prepare for a major call by pulling context from your calendar, Slack, email, and past meeting notes. It also demonstrates how to set up recurring tasks that run automatically on your preferred schedule.

4 minClaude Cowork
Loading