Loading

Delegating your first task in Claude Cowork

Claude Cowork lets you hand off complete tasks to Claude — working directly with files on your computer, your connected tools, and your browser. This video walks through the basics: setting up folder access and connectors, delegating your first task, and reviewing Claude's plan before it makes changes on your machine.

4 minClaude Cowork
Loading