Loading

Financial analysis workflows with Claude

Learn complete financial analysis workflows using a three-phase approach: retrieving data, analyzing information, and creating professional deliverables.

7 minClaude

This article demonstrates how to use Claude for complete financial analysis workflows, from data retrieval through final deliverables. Each workflow follows a three-phase approach: retrieving data from integrated sources, analyzing the information to generate insights, and creating professional outputs for decision-making.

Understanding the Workflow Approach

The Three-Phase Process

Effective financial analysis with Claude follows a structured approach that mirrors traditional analytical workflows. The process begins with data retrieval from integrated sources, moves through systematic analysis of that data, and concludes with creation of professional deliverables. This structure ensures completeness while maintaining flexibility for different analytical objectives.

  1. Retrieve: Pull data from integrated sources including Daloopa for SEC filings and fundamentals, and S&P Global for comprehensive market data. Using each provider's data may require a separate subscription or API key from that provider. The retrieval phase establishes the factual foundation for your analysis.
  2. Analyze: Process and interpret the retrieved data to identify trends, calculate metrics, and generate insights. This phase transforms raw data into actionable intelligence through calculations, comparisons, and pattern recognition.
  3. Create: Generate professional deliverables including investment memos, presentations, financial models, and interactive dashboards. The creation phase packages your analysis into formats suitable for decision-making and communication.

Setting Up Your Workspace

Before beginning your workflow, establish a proper workspace to maintain context and organization:

  • Create a project for your analysis
  • Upload any reference documents such as previous analyses or style guides

For detailed project setup instructions, see What are projects? The examples that follow assume you have the necessary integrations enabled and have created a project workspace.

Workflow 1: Single Company Investment Memo

Scenario Overview

This workflow demonstrates creating an investment memo for a potential equity investment using publicly available data. The example uses Microsoft as the target company, but the approach applies to any public company with sufficient data coverage. The final output is a concise investment memo suitable for investment committee review or initial screening documentation.

Phase 1: Retrieve

Begin by gathering comprehensive financial data from multiple sources. Start with fundamental data:

Using Daloopa, retrieve Microsoft's revenue, operating margins, and free cash flow for the last 12 quarters. Also pull segment revenue breakdowns for the same period.

This retrieval provides the core financial metrics needed to assess operational performance and cash generation. The segment data reveals which business units drive growth and profitability. After retrieving fundamental data, gather valuation perspectives:

Using S&P Global data, identify Microsoft's main competitors from SEC filings and retrieve their revenue growth and operating margins for comparison. Also pull Microsoft's key business relationships including major customers and strategic partners.

Combining data from multiple sources provides both quantitative metrics and competitive context. Daloopa supplies the raw financial data while S&P Global adds competitive positioning through peer comparisons and business relationship mapping.

Phase 2: Analyze

With data retrieved, move to analysis that transforms raw numbers into insights:

Analyze the trends in Microsoft's cloud segment growth versus overall company growth. Calculate the free cash flow conversion rate and compare margins to the prior year. Also compare Microsoft's revenue growth and margins against the competitors we identified to assess relative performance. Identify any notable changes in segment mix and flag any customer concentration risks from the business relationships data.

Claude processes the retrieved data to identify patterns and calculate key ratios. The analysis reveals whether cloud services are becoming a larger portion of the business, how efficiently the company converts earnings to cash, and whether profitability is improving or declining.

Consider requesting additional analytical perspectives based on initial findings. If the cloud segment shows accelerating growth, you might ask Claude to analyze whether competitors are experiencing similar trends. If margins are expanding, request a comparison to peer margins to determine if this is company-specific or industry-wide.

Phase 3: Create

Transform your analysis into a professional investment memo:

Create a 2-page investment memo for Microsoft including: executive summary with investment recommendation, business overview with segment analysis, financial performance highlighting the trends we identified, valuation using fair value compared to current price, and key risks. Format as a Word document.

The resulting memo synthesizes all previous analysis into a structured document.

This workflow produces a professional investment memo suitable for initial screening or committee review, created entirely from publicly available data through Claude's integrations.

Workflow 2: Competitive Analysis Presentation

Scenario Overview

This workflow creates a presentation comparing companies within a sector to identify the most attractive investment opportunity. The example analyzes SaaS companies, but the methodology applies to any sector where comparable metrics exist. The output is a presentation suitable for investment committee discussions or client meetings.

Phase 1: Retrieve

Start by gathering comparable metrics across your peer group:

Using S&P Global, retrieve market cap, P/E ratios, revenue growth, and EBITDA margins for these 3 SaaS companies: CRM, NOW, and DOCU for the last fiscal year.

This establishes the baseline comparison metrics. Market cap provides size context, P/E ratios show relative valuation, revenue growth indicates momentum, and EBITDA margins reveal operational efficiency. After establishing the snapshot view, gather trend data:

Also get their quarterly revenue for the last 8 quarters to analyze growth consistency.

The quarterly data reveals whether growth is accelerating, decelerating, or remaining steady. This helps distinguish between companies with sustainable growth versus those experiencing temporary momentum.

Phase 2: Analyze

Process the data to identify relative attractiveness:

Rank these companies by revenue growth and margin expansion. Calculate the PEG ratio for each. Identify which companies are gaining market share based on relative growth rates. Flag any companies with declining margins.

Phase 3: Create

Transform the comparative analysis into a presentation:

Create a PowerPoint presentation with 6 slides: title slide, market overview with sector growth, comparative metrics table ranking all the companies, growth trajectory charts showing quarterly revenue trends, valuation comparison with P/E and PEG ratios, and investment recommendation slide highlighting the most attractive opportunity.

Workflow 3: Portfolio Performance Review

Scenario Overview

This workflow analyzes an existing portfolio to create performance reporting for quarterly reviews. The example uses a concentrated technology portfolio, but the approach scales to any holdings where data is available. The output is an interactive dashboard suitable for internal review or client reporting.

Phase 1: Retrieve

Gather performance and fundamental data for all holdings:

Using FactSet, retrieve the following for my technology holdings (MSFT, AAPL): total returns for 1-month, 3-month, YTD and 1-year periods, current price and 52-week high/low, latest quarterly revenue and earnings with year-over-year growth rates, forward P/E ratios and consensus analyst ratings, and any recent earnings surprises. These holdings represent 60% of my portfolio with initial investments made in Q1 2024.

This provides data spanning performance metrics, valuation multiples, fundamental growth indicators, and forward-looking analyst sentiment.

Phase 2: Analyze

Perform portfolio-level and position-level analysis:

Calculate the weighted average portfolio return based on position sizes for each time period. Compare each holding's total return against the NASDAQ-100 index returns. Rank holdings by YTD performance and identify any laggards. Calculate which positions have beaten or missed earnings expectations in the last quarter. Assess relative valuation by comparing each stock's forward P/E to its 5-year average.

This analysis provides multiple perspectives: weighted returns show overall portfolio performance across different time horizons, benchmark comparison reveals alpha generation, earnings surprise analysis indicates execution quality, and valuation assessment identifies potential rebalancing candidates.

Phase 3: Create

Generate an interactive dashboard for the portfolio review:

Create an interactive artifact showing: portfolio summary with weighted returns for each period and performance versus benchmark, individual position cards showing total return, consensus rating, forward P/E, and recent earnings surprise, a waterfall chart showing each position's contribution to total portfolio return, and a scatter plot comparing YTD returns against forward P/E ratios to identify value opportunities. Include drill-down capability for each holding to see detailed performance metrics.

Artifacts can be shared with other members of your organization. The interactive nature allows stakeholders to explore the data without requiring multiple static reports.

Next Steps

  • Review integration guides to understand data availability for your specific use cases.
  • See Prompting Strategies for Financial Analysis for techniques to optimize your workflows.
  • Test workflows with smaller datasets before scaling to full analyses.
  • Save successful prompt sequences as templates for recurring analyses.