Loading

Find funders and report on grants with Claude for Nonprofits

Create a map of where your records are kept and a voice guide, then follow a nonprofit as it finds funders and drafts a grant report. In each step you ask Claude for research or a first draft based on your organization's documents, then review it before you use it.

10 minClaude Cowork
Loading

The last few months of the year are a busy time for fundraising. You may have grant deadlines coming up, with your year-end appeal close behind. At many nonprofits, the person running the programs is also the one raising the money and writing every letter, proposal, and report. Claude can handle the first pass of that work:

  • Finding funders that give to your cause
  • Checking their eligibility requirements
  • Pulling figures from past proposals into a new draft
  • Choosing a story for your appeal
  • Comparing your outcomes and spending with your award letter

You describe the task and share your organization's documents. Claude prepares a draft, cites its sources, and tells you what's missing. Then you review the draft before you use it.

The tutorial below covers what to set up first, then breaks down two of the fundraising skills: finding funders who fit, and showing funders what their grant made possible. The example follows Kofi Mensah, the development director at Maple Hollow After-School Project, a fictional nonprofit with a reading program. All people, data, documents, and figures are fictional.

Set up once

Start by having Claude create a map of where your records are kept and a voice guide for your organization's writing style. Every other skill in the plugin uses both.

1. A map of where your data lives

Your records are probably kept in several places: donor and gift records in a donor database, grant files on a shared drive, budgets somewhere else. Claude creates a map that lists each kind of record and where you keep it, so Claude knows where to look for future tasks.

In this setup, Kofi asks Claude to map where Maple Hollow keeps its records, using the /where-things-live skill.

Here is what the skill is built to do:

  • Claude asks you where you keep each kind of record.
  • Claude saves the name of the tool or place where each record is kept, without saving any details from your records.
  • Claude shows you the whole map in the chat, then confirms it's saved to memory.
  • From then on, the other skills check the map before they ask you where a record is kept.
Loading

Now Kofi has a map of where Maple Hollow keeps each kind of record.

Before you act:

  • Review the entire map when Claude shows it to you, and correct any location that's wrong.
  • If you aren't sure where a record is kept, say so. Claude offers to look in your connected tools. You can come back and update the map once you find it.
  • Connect the tools on your map wherever a connector is available. The map tells Claude where a record is kept, and the connector lets Claude open it.

What you need:

  • Memory turned on, and a task that runs in the cloud. The skill also runs without memory, but the map isn't saved for later chats.
  • No documents required
  • A general sense of where your team keeps each kind of record

Try it:

I want to stop explaining where our records are in every chat. Can you ask me about each kind of record and put my answers in a map? Show me the map before you save it.

2. A voice guide

Your organization has a unique voice: its writing style and tone, what it calls the people it serves, and how it asks for support. A voice guide codifies that voice in writing so every draft sounds like your organization, whoever writes it.

In this setup, Kofi asks Claude to make a voice guide for Maple Hollow from three of its past letters, using the /org-voice-guide skill.

Here is what the skill is built to do:

  • Claude looks for an existing voice guide first. If there isn't one, Claude builds a guide from your organization's existing materials and asks you questions to fill in the rest.
  • Claude marks which guidelines are its own suggestions.
  • Claude writes a short sample in your organization's voice and saves the guide once you confirm the sample sounds right.
  • Claude offers to share the finished guide with your team and add it to your map, so the other skills can use your organization's voice for future drafts.
Loading

Now Kofi has a short voice guide for Maple Hollow that Claude can use in later drafts.

Before you act:

  • Read the sample out loud. If part of it doesn't sound like your organization, tell Claude which part and give it feedback before you approve the guide.
  • Check that your examples cover each audience you write to, such as donors, funders, and the people you serve. That's how Claude learns your organization's voice for each one.

What you need:

  • Your organization's voice or style guide, if it has one
  • Three to five examples of your organization's materials, like newsletters, website pages, grant applications, or donor letters. Claude can find them in your connected tools, or you can attach them to your message.

Try it:

Can you learn how we write, so your drafts sound like us? Use [the materials you chose]. Show me the guide and a sample so I can check it sounds right.

Find funders who fit

One of the most time-consuming parts of applying for grants is figuring out which funders to approach. You're looking for funders that give to your cause, in your area, to organizations your size. You also have to keep track of who already funds you.

In this section, Kofi asks Claude to find funders for one of Maple Hollow's programs, using the /funder-and-grant-research skill.

Here is what the skill is built to do:

  • Claude reviews your documents before it asks you any questions.
  • Claude finds foundations, companies, agencies, and individual donors that give to causes like yours.
  • Claude finds open grants you can apply for, and cites each funder's website for its eligibility requirements and deadline.
  • Claude tells you when it can't confirm a deadline or a grant amount.
Loading

Now Kofi has a short list of prospective funders for Maple Hollow's reading program, with the strongest fit first.

Before you act:

  • Follow the source link for each funder and make sure Claude's summary matches the funder's website. Remove any funder that doesn't match.
  • Confirm each deadline on the funder's website before you plan around it, because deadlines and priorities change.
  • Review any details Claude couldn't confirm, and ask the funder about any that aren't on its website.

What you need:

  • A description of the program you're raising money for
  • The types of funders or funding opportunities you're looking for
  • Your list of current funders

Try it:

Can you find funders that fit [program name], and skip anyone who already funds us? I want a short list so I can decide who to approach first.

Show funders what their grant made possible

You've put a funder's grant to work in your programs. Now it's time to show the funder the results: how your outcomes and spending compare with the goals and budget in your award letter.

Maple Hollow has a report due to the Maple County Community Foundation, which funds its reading program. In this section, Kofi asks Claude to draft that report, using the /grant-reporting skill.

Here is what the skill is built to do:

  • Claude reports your outcomes against each goal in your award letter and your spending against each budget line.
  • Claude takes each figure from your documents, cites the source, and shows its work for any figure it calculated.
  • If the report needs a figure or an explanation that isn't in your documents, Claude adds a placeholder in brackets.
  • Claude asks you for what your documents can't explain, like why a result came in under the goal.
Loading

Now Kofi has a draft report that follows the Foundation's form, with a source for every figure. Next, Kofi will add the missing figure and the explanations, then submit the report.

Before you act:

  • Make sure the figures in the draft match your program and financial records.
  • Wherever the draft has a placeholder, add the missing figure or write the explanation yourself.
  • If a result fell short or a budget line ran over, talk to your program officer before you submit the report.

What you need:

  • The funder's report form or template
  • Your award letter or grant agreement
  • Your outcomes for the reporting period
  • Your spending by budget line

Try it:

We owe [funder] a report on our grant. Can you draft it using their form, show the source of every figure, and leave a placeholder where a number is missing? I'll write the reason for any line where we spent more than we planned.

Work with Claude on other fundraising tasks

The fundraising skills also cover these tasks. To start one, describe the task and share your documents.

  • Check your fit for a grant (/funder-and-grant-research). Before you put time into an application, it helps to know whether your organization meets the funder's requirements. Share the request for proposals and documents that describe your organization, and Claude rates each requirement "Met", "Not met", or "Can't tell yet". For each requirement rated "Can't tell yet", share what's missing and ask Claude to check again.
  • Write a letter of inquiry or a proposal (/grant-proposal-writing). Share the funder's application guidelines, one or two past proposals, and your latest outcomes report, and Claude bases the draft on them. Make sure every figure matches the source Claude cites, because Claude can make mistakes.
  • Prepare for a funder call, then follow up (/donor-and-funder-relations). Tell Claude who the call is with and what you want from it, and Claude prepares a brief from your records and public sources. Ask Claude to tell you what it couldn't find, and track down those details before the call. After the call, share your notes, and Claude writes them up and drafts the thank-you note.
  • Thank your donors (/donor-and-funder-relations). Share this year's gift records, and Claude writes each thank-you letter with the amount, date, and purpose of the donor's gift, then lists the letters that need a closer look. Read those first.
  • Draft your year-end appeal (/donor-and-funder-relations). Share your gift records and one story from your program that the person in it agreed to share, and Claude bases the appeal on them. Read the appeal for any figure or story you didn't give Claude. If Claude can't cite a source for it, cut it.

Keep the review habit

Claude can take a draft up to the point of sending. Before you send it, ask these three questions:

  • Is each claim sourced? Every figure and claim should have a source you can check.
  • Is each gap marked? Look for a bracketed placeholder wherever a figure, name, or date is missing.
  • Is any fact stated that you didn't provide? If so, ask Claude for the source.

Then decide whether to use the draft, revise it, or start over.

You can review a board update, a job posting, or any other draft the same way.

Learn more