Loading

Get reliable JSON output from Claude

Tell Claude exactly what JSON you need, and check that Claude finished writing it.

8 minClaude Platform

When you ask for JSON in a prompt, Claude might use different field names from one reply to the next. But your app needs the same fields every time.

For example, a company that manages apartments has an app where tenants report problems. A tenant writes, "I'm in apartment 4B, and the pipe under my kitchen sink is leaking." The app asks Claude to turn the tenant's message into a repair ticket:

json
{
  "unit": "4B",
  "trade": "plumbing",
  "urgent": true,
  "summary": "The pipe under the kitchen sink is leaking."
}

The app then reads the ticket and sends a plumber to apartment 4B. To help each tenant, the app needs these four fields in every ticket.

To get the same fields every time, list the fields in a JSON schema, and send the schema with your request. Then check that Claude finished the reply.

Write a JSON schema

A JSON schema lists the fields that you want from Claude and the type of value that goes in each field, such as text or a number. Include only the fields that your app needs, because extra fields make Claude's replies slower and more expensive.

For example, the repair app needs four fields in each ticket:

  • unit: the apartment that needs a repair
  • trade: the kind of worker to send
  • urgent: whether the worker needs to come right away
  • summary: a short description of the problem

Here's the JSON schema for a repair ticket:

python
TICKET_SCHEMA = {
    "type": "object",
    "properties": {
        "unit": {"type": "string"},
        "trade": {
            "type": "string",
            "enum": ["plumbing", "electrical", "heating", "other"],
        },
        "urgent": {"type": "boolean"},
        "summary": {"type": "string"},
    },
    "required": ["unit", "trade", "urgent", "summary"],
    "additionalProperties": False,
}

The schema has three main parts:

  • properties lists each field and its type. For example, urgent is a Boolean, so the value is always true or false. For trade, the enum list gives the values that Claude can choose from. Claude might change a value's capitalization, so your app should ignore capitalization when it reads the value.
  • required lists the fields that every ticket must include.
  • additionalProperties is set to False so that Claude doesn't add other fields. The API requires this setting.

Send the schema with your request

To send your JSON schema to Claude, add the schema to output_config in your request. With Claude Opus 5, the finished reply then follows the schema. This feature of the Claude API is called structured outputs.

For example, here's how the repair app sends Claude a tenant's message and the schema:

python
import anthropic

client = anthropic.Anthropic()


def ask_claude(message, max_tokens):
    return client.messages.create(
        model="claude-opus-5",
        max_tokens=max_tokens,
        messages=[{
            "role": "user",
            "content": f"Write a repair ticket for this message: {message}",
        }],
        output_config={  # send the schema
            "format": {"type": "json_schema", "schema": TICKET_SCHEMA}
        },
    )

The prompt doesn't need to list the fields, because the schema already does.

Quick check

A calendar app asks Claude to find the name and date of an event in an email. The app needs fields called name and date, but Claude sometimes calls the first field title. How can the app's developers get the same fields every time?

Check that Claude finished the reply

Even with a JSON schema, Claude might stop before the JSON is complete. And on models later than Claude 5.5, the reply might not follow the schema. Before your app uses the JSON, check stop_reason in the API response. The stop_reason value tells you why Claude stopped, so your app can catch both problems:

stop_reasonWhat it meansWhat to do
end_turnClaude finished the replyUse the JSON
max_tokensClaude reached the max_tokens limit in your requestTry again with a higher limit
refusalClaude declined to replyHave a person handle the request
schema_enforcement_failedClaude's reply didn't follow the schemaTry again once, or have a person handle the request
Any other valueClaude stopped for another reasonDon't use the JSON

For example, the max_tokens value in your request limits how much Claude can think and write. If Claude reaches the limit in the middle of a repair ticket, the ticket gets cut off:

plaintext
{
  "unit": "4B",
  "trade": "plumbing",
  "urgent": true,
  "summary": "The pipe under the

The API doesn't return an error when a reply gets cut off, so your app needs to check stop_reason every time. Here's how the repair app checks:

python
import json


def handle_message(message):
    response = ask_claude(message, max_tokens=4000)
    if response.stop_reason == "max_tokens":  # cut off, so try again
        response = ask_claude(message, max_tokens=16000)

    if response.stop_reason == "end_turn":  # finished, so use the JSON
        text = next(b.text for b in response.content if b.type == "text")
        send_worker(json.loads(text))
    else:  # anything else, so ask a person
        send_to_manager(message)

If Claude finished the ticket, the app sends a worker. If the ticket is cut off twice or Claude stops for any other reason, the app sends the tenant's message to the building's manager.

The code above doesn't handle API errors, such as a rate limit error. In your own app, handle those errors too, so that no message gets lost.

A finished ticket can still have a wrong detail, such as the wrong apartment. So before the app sends a worker, it should check that the tenant lives in the apartment on the ticket.

Loading

Try it in your own app

Choose a request in your own app that needs JSON from Claude. Then follow these steps:

  1. Write a JSON schema with the fields that your app needs.
  2. Add the schema to output_config in your request.
  3. Check stop_reason before your app uses the JSON. If the reply was cut off, try again with a higher limit.
  4. Test your code by setting max_tokens to 20 in your first request. Claude's reply should get cut off, and then your app should try again.
  5. Change max_tokens back.