Claude Cowork(opens in new tab) takes on whole tasks across your files and connected tools to deliver finished work. It reads from your folders and the services you connect, does the work over many steps, and saves the result where you can open it.
1. Open Claude
Open the Claude desktop app(opens in new tab) or claude.ai(opens in new tab) and sign in. If your home page has a Cowork tab, select it; otherwise just start a new conversation. Use the desktop app when the work involves files on your computer.
2. Run /setup-claude for a guided setup
In a new conversation, type /setup-claude and press enter.
Claude walks you through setup in the conversation: pick your role, install a plugin matched to it, and connect the tools that plugin uses — Slack, Google Workspace or Microsoft 365, and whichever systems your role lives in. New users will see a Set up Cowork banner that starts the same flow; the skill works anytime you want to revisit it.
A plugin(opens in new tab) packages the skills(opens in new tab), connectors(opens in new tab), and slash commands for a role, so finishing setup leaves you with a starting point for real work, not an empty session. You can browse all plugins in Cowork(opens in new tab) or add more connectors from Customize(opens in new tab) in the sidebar.
3. Give Claude Cowork a place to work
Select Work in a folder in the chat bar to pick where Claude can read context from and save finished work back to.
With a working location set, Cowork finds what's relevant on its own and writes the result there as a real file you can open, share, or keep editing.
- A folder on your computer (in the desktop app) — Cowork reads what's there and saves new files alongside it. Scope it to one piece of work, or point it at a broader directory that several tasks share.
- A Project(opens in new tab) — keeps its own files, instructions, and memory across sessions. Create one from Projects in the sidebar.
4. Try your first task
Start a new task with something from your to-do list: a task that's spread across your tools, takes several steps, or needs real work on your computer. Set the working folder and describe the result you need.
- Turn the research in this folder into a one-page brief.
- Write a status summary from last week's Slack and Linear activity.
- Update the forecast model with the figures from these PDFs.
Type / for the slash commands your plugin installed, or browse Cowork use cases(opens in new tab) for more by role.
Learn more
- Customize Cowork(opens in new tab) — add the skills and plugins for your role.
- Use plugins in Claude(opens in new tab) — add, update, and see what a plugin adds to a session.
- Use Cowork safely(opens in new tab) — what Cowork can access and how approvals work.