Loading

Getting good at Claude: A research-backed curriculum

What research shows about how people get better at working with Claude, and a curriculum model you can adapt for your organization.

6 min

When we launched the AI Fluency Index, we wanted to understand how people get better at working with Claude over time. The early data came from Chat, and it told a consistent story: fluency develops along two tracks that behave very differently. Some skills grow naturally with practice, and others require deliberate, repeated teaching. That finding shaped how we think about onboarding and in-product learning, and it gave organizations a starting point for building their own Claude training.

Since then, we've extended the Index to Claude Code and Claude Cowork, bringing the total to over 50,000 conversations across the 11 behavioral AI fluency indicators. Fluency has a shared structure across all three surfaces, but each product has its own entry point. What "getting good at Claude" looks like depends on which Claude you're using, and if you're responsible for helping a team build fluency, that distinction matters for what you teach first.

Chat, Claude Code and Cowork features ringed around the signature moves, from shaping one response to every response.

This piece walks through what we found and offers a simple curriculum model you can adapt for your organization.

Each product has a signature move

Each Claude surface rewards a different behavior at the start. We call this the signature move: the gateway behavior that, when present, lifts the other fluency indicators most reliably.

In Chat, the signature move is iterating. Users who refine through follow-up turns show stronger fluency on every other dimension we measure, and users who send one message and leave show almost no critical evaluation at all. Iteration creates the space where other skills develop.

In Claude Code and Claude Cowork, the signature move is clarifying the goal. Both agentic surfaces reward users who state what they want clearly before Claude starts working. Users who clarify the goal also specify format more often, set interaction style more deliberately, and break down tasks more effectively. Goal clarity clusters with the full range of Description behaviors in a way that iteration doesn't on these surfaces.

For anyone building Claude training for their organization, the implication is that onboarding should teach the signature move first. A Chat curriculum that doesn't establish iteration early will struggle to build anything on top of it. A Claude Code or Claude Cowork curriculum that doesn't establish goal clarity will produce users who hand off vague requests and then wonder why the output missed the mark.

The Description spectrum develops with practice

After the signature move, learners advance along what we call the Description spectrum: the range of options available for shaping what Claude gives you. The spectrum is organized by durability, or how long the feature affects your interactions with Claude. At the basic end, shaping happens in the moment and affects one response. You iterate, you add context, you upload a file. At the advanced end, shaping happens in configuration and affects every response that follows without as much effort from you. You set up a Project, you write a CLAUDE.md, you schedule a workflow.

The encouraging finding here is that Description skills appear to grow organically and non-linearly with time and exposure. Users who've been around longer provide examples more often, set interaction style more deliberately, and communicate tone expectations more clearly. People who keep using Claude find their way to these skills on their own, so if your training time is limited, simply exposing people to different types of Description they can practice with Claude should prove fruitful.

The Discernment spiral has to be taught

Discernment, the set of behaviors around evaluating what Claude gives you back, develops very differently. It doesn't grow with tenure. It doesn't transfer from feature familiarity.

Part of this is explained by a shift in how verification happens. When Claude edits a file or produces a report, users can see what it did. They review the diff, run the test, skim the output. This observational verification is real, and our indicators don't fully capture it because you don't type "is this right?" when you can simply look. But observation only catches errors you can see. It misses wrong assumptions, missing context, and plausible-but-false claims. A diff that compiles can still encode the wrong approach, and a report that reads cleanly can still cite the wrong source.

Also, as tasks that were formerly done by early career employees are increasingly automated by Claude, intentional programs to teach people “what good looks like” will be required.

If your training time is limited, Discernment is where to concentrate it.

A simple curriculum model

Put simply, the teaching sequence is:

  1. Teach the signature move first
  2. Advance along the Description spectrum
  3. Revisit Discernment at every step

Every product learning experience, whether it's a formal module or a quick team session, should reinforce the product's signature move, introduce learner-relevant features, and close with a Discernment check. Building in a "now question it" step is what keeps critical evaluation in the loop.

The tables below map this model to each product. Use them as a starting point for your own curriculum, adapting the features and checks to match what your team actually uses.

Chat

Signature move: iterate. Refining through follow-up turns.

Durability levelFeaturesTeaching approachDiscernment check
BasicIteration, model selection, file uploads, web searchShow, then let people explore with their own tasksIs this response actually usable, or does it need another turn?
MiddleArtifacts, thinking and effort, connectorsPair creation with format specification; position higher effort as "when you want Claude to think harder"Read the thinking. Does the reasoning hold, or did Claude just sound confident?
LastingProjects, custom instructions, memoryShow how a well-set-up Project changes every conversation in itIs your Project feeding Claude the right context, or just more context?

Claude Code

Signature move: clarify the goal. Stating what you want before Claude starts running.

Durability levelFeaturesTeaching approachDiscernment check
BasicPrompt clarity, file references, model selectionOne clear goal, one agentic run, then reviewBefore you accept the diff, ask Claude what it assumed
MiddleSkills, slash commands, MCPsShape a repeatable capabilityTest the capability on a case it might get wrong
LastingCLAUDE.md, hooks, subagentsShape every session in the repoAudit your configuration. Is Claude using it the way you expect?

Claude Cowork

Signature move: clarify the goal. Writing a brief that names what you need before Claude executes.

Durability levelFeaturesTeaching approachDiscernment check
BasicThe initial prompt, model selection, embedded questions, output reviewWrite a self-contained prompt; check what you got backBefore you use this, ask: what would make it wrong?
MiddleConnectors, plugins, skillsShape a repeatable fetch-or-produce patternDid the connector pull what you actually needed, or just what was easy to find?
LastingScheduled workflows, multi-step automationsShape work that runs without youWhen did you last verify this workflow still produces good work?

Where to go from here

The AI Fluency Index continues to track these patterns monthly, and we'll keep publishing what we learn as the products evolve and the dataset grows. If you're building Claude training for your organization and want to ground it in this research, the AI Fluency framework and courseware are freely available, and you can sign up for the AI Fluency newsletter to get notified about new research on AI fluency.

We're particularly interested in hearing from teams experimenting with Discernment instruction on agentic surfaces, since that's where the data suggests the biggest gap between what users do naturally and what good practice requires. If you're running something along those lines, we'd love to learn from it.