Claude is an AI assistant made by Anthropic. It can read your documents, draft and edit, work across your tools, and reason through hard problems with you. Here's what to know on your first day, and where to go once it clicks.
Your first prompt
Just write to Claude in plain language. The tips below help, and if anything in your request is unclear you can ask Claude to ask you questions before it starts. You can attach documents to give it more to go on.
Your first prompt doesn't have to be perfect. If the answer isn't quite right, say so and Claude will adjust. A little further down you'll set up a task of your own, with your files and tools connected.
What a Claude response can look like
Claude answers in whatever form the task calls for, and the list keeps growing. Ask for the thing you actually need, whether that is a plain answer, a chart drawn inline, a deck, a design or a doc made in the conversation, a spreadsheet for Excel, or a recipe you can cook from. Claude makes it, and you steer it.
Plain text
The default is a useful answer in the chat.
Inline visuals
Diagrams, charts, and interactive explainers drawn inside the response. Ask "show me how this works" or "chart this data" and the visual appears alongside the words. More on custom visuals(opens in new tab).
Artifacts
The work product itself, made in the conversation and opened beside the chat. Several kinds have their own editors, and anything else becomes an interactive artifact.
- Claude Design: screens, flows and visuals laid out as artboards you can edit by hand, in your design system.
- Claude Slides: a deck you can present in Claude, download as PowerPoint or PDF, or export to Google Slides.
- Claude Docs: a document your team reads, comments on and edits in place with Claude.
- Claude Sheets: a spreadsheet with formulas that you, your team and Claude edit together. In beta on paid plans.
- Claude Whiteboards: a shared board where you, your team and Claude map out ideas together. In beta on paid plans.
- Claude Data: a dashboard of your data, where each chart shows when its data was last refreshed. Available on paid plans.
- Claude Motion: an animated explainer, chart or product walkthrough you can download as an MP4 file. In beta on Team and Enterprise plans.
- Interactive artifacts: ask for a planner, a calculator or a small tool and Claude builds it to use right there.
Ask Claude to change any of them, or edit a design, deck, doc, sheet, board or dashboard directly. You can share them with your team, and you'll find them again in the Artifacts tab in the sidebar. On an Enterprise plan, an organization Owner chooses which of these are on. More on artifacts(opens in new tab).
Files
When you need the file format itself, such as a spreadsheet for Excel, a PDF to send on or a deck to open in PowerPoint, Claude creates the file for you to download, open in Google Drive, or open in the app that owns it. More on file creation(opens in new tab).
Cards
Ready-made answers for everyday asks, such as the weather, a recipe with a step-by-step cooking mode, places on a map, or a draft you can send from your email, plus cards from the apps you connect. More on visual and interactive content(opens in new tab).
Set up your first task
You've seen what Claude can give back. Now set up your first task. The walkthrough below covers what to give Claude, which controls to set, and how to ask for what you need.
The + menu has a few more options for when a task needs them:
- Connectors(opens in new tab): let Claude read and act in the apps you already use, such as your email, calendar, drive, chat and CRM. Turn one on once and every conversation can search it, quote from it and, where you allow it, write back. Browse the directory(opens in new tab).
- Web search(opens in new tab): on by default for Free, Pro, Max, and Ultra plans. On Team and Enterprise plans it's off by default, and an admin can turn it on. When the answer should come only from your documents, turn it off or, if your + menu has no web search toggle, tell Claude in your prompt not to search.
- Research(opens in new tab): runs many searches and returns one cited brief. It takes minutes, so save it for the big questions. Available on paid plans.
- Skills(opens in new tab): saved instructions for work you do the same way every time, including a tone or format you want on demand. On most paid plans, you can also record yourself(opens in new tab) doing a task once in the Claude desktop app and keep it as a skill.
- Add folder (desktop app(opens in new tab)): hand Claude a whole folder on your computer to read from and save into, instead of uploading files one at a time. Available on paid plans.
See when to use Web search, Extended thinking, and Research(opens in new tab).
What Claude remembers
Once you've explained your project, your team, or how you like to work, you shouldn't have to explain it again. A few features carry the important things forward so each conversation starts where the last one left off:
- Projects(opens in new tab): a place for one ongoing piece of work. Add the files Claude should always have on hand, write a few lines of instruction (the brand voice, the format, the things to never forget), and every conversation inside starts already knowing them. Make one when you keep re-uploading the same files or re-explaining the same rules.
- Instructions for Claude(opens in new tab): a short note in Settings that Claude keeps in mind in every conversation, such as who you are, what to assume and how to talk to you. Set it once and it applies everywhere.
- Memory(opens in new tab): what Claude remembers about you across conversations, such as your team, your projects and how you like to work. It fills in as you go, and you can read or edit it any time. If it isn't on yet, turn it on in Settings.
Beyond the chat window
Chat is where most people start. The same Claude shows up in a few other places, shaped for different kinds of work.
- The desktop app(opens in new tab) brings the same chat onto your computer and adds quick entry from anywhere. On Mac, quick entry also lets you send screenshots and dictate.
- Claude Code(opens in new tab) is Claude in the terminal and editor, for engineers and developers.
- Claude Design(opens in new tab) now starts from a conversation, from your list of artifacts(opens in new tab), or from Design in the sidebar if you have it. It lays out screens, flows and prototypes as artboards you can edit by hand, in your design system.
- Claude Tag(opens in new tab) brings Claude into your team's Slack workspace. Tag Claude in a channel or thread and it carries out the task there, working from the conversation and the tools your admin has connected.
- Claude also runs inside the apps where you already work: Excel(opens in new tab), Word(opens in new tab), PowerPoint(opens in new tab), Outlook(opens in new tab), Chrome(opens in new tab), and on mobile(opens in new tab).
Asking Claude about Claude
When you're not sure what a button does or why an answer fell flat, Claude can help you troubleshoot:
- Ask how a feature works: "What does Research do, and when would I use it instead of web search?"
- Get a sharper prompt to improve your output: "Ask me questions about what I’m trying to do, then write me a better prompt."
- Screenshot what you don't recognize: Claude reads images. Drop in a screenshot of any Claude screen and ask what something does.