Loading

Getting started with Claude for finance

What Claude can do for finance teams, how to set it up with your data and templates, and how to try a first task with your team.

15 minClaude

Finance teams spend much of their time gathering numbers, explaining them, and getting them reviewed. A lot of that work comes back on a regular schedule.

Claude can help with each of those steps. It can work from your own data and templates, draft the explanation, and point to its sources so a reviewer can check them. With your sources connected, you can finish the work with your team and set up the parts that repeat.

What Claude can do in your finance work

After you give Claude access to your finance tools and work, it can help you create:

  • Reports and commentary from your own numbers: such as variance commentary, a board update, or a budget summary, as a doc, slides, or a dashboard.

  • Drafts your team can finish together: a reviewer can edit the work directly or leave a comment asking Claude to make the change.

  • Work that follows your templates and rules: a project can hold your files and instructions, such as a reporting template or an account mapping.

  • Recurring work, ready on time: such as a flash report after close or a weekly cash summary, saved as a skill or run on a schedule.

1. Get set up once

After setup, chats in your finance project start from your ledger exports and templates, without you pasting anything in.

Connect your ledger and your files

A connector gives Claude access to a tool your team already uses, such as your ledger. Claude can then look up the numbers it needs, so you don’t have to export and upload them first.

  • Add connectors: connect your ledger first, then the place where your workbooks and templates are stored.
  • Permissions: in each connected tool, Claude works through your account, so it has the same access you do.
  • Approvals: depending on your permission setting, Claude asks for your approval before an action such as changing a record. Scheduled tasks have their own approval mode, and a new one may be set to act without asking. After you create one, open it and check its mode.
NetSuite
GL detail, balances, and budget lines for close and variance questions.
Connect
Ramp
Your Ramp spend data, for a closer look at a variance.
Connect
Microsoft 365
Workbooks, templates, and past commentary in SharePoint or OneDrive.
Connect
Snowflake
Actuals and budget tables, if finance reports from a data warehouse.
Connect

If your books are in QuickBooks, Xero, or another system, browse all finance connectors.

Add the Finance plugin

The Finance plugin gives Claude a method for variance analysis, reconciliation, journal entries, and other close tasks before you’ve written any instructions. Each method is a skill, a written procedure Claude follows for one task. Once you’ve added it, you can use these skills in any chat by typing / and the skill’s name. You can also customize the plugin so its skills follow your team’s process.

FinanceStreamline finance and accounting workflows, from journal entries and reconciliation to financial statements and variance analysis. Speed up audit prep, month-end close, and keeping your books clean.
Add
/variance-analysisDecompose financial variances into drivers with narrative explanations and waterfall analysis.
/reconciliationReconcile accounts by comparing GL balances to subledgers, bank statements, or third-party data.

Create a Variance review project

A project keeps the files and instructions you reuse in one place, and each chat you start there uses them. The example below is a project for monthly variance commentary. You could also make one for board reporting or the annual budget.

  1. Open Projects and click New project.
  2. Name the project. If you see a Project coordinator switch, make sure it’s off so you can share the project with your team. Then click Create project.
  3. Add your own versions of the files shown below, or the closest files you have. Last month’s approved commentary is there as an example of your format. Copy the instructions below into your project’s instructions, and change the details to match your team.
  4. After each close, add that month’s budget-vs-actuals export, with its transaction detail.
  5. From now on, start new chats about variance commentary in this project.

Share the project with financial planning and analysis (FP&A) so analysts work from the same template, mapping, and threshold. Sharing needs a Team or Enterprise plan. Give Can edit to whoever owns those files and Can view to everyone else, because editors can also change who has access. Everyone you share it with can open its files, so leave out payroll detail and anything else they shouldn’t see.

Variance review

Instructions

Use only numbers from the files in this project or from our connected ledger, and give the export row or account for each figure. A variance is material when it is over 10% or $10,000. A positive variance on an expense line is unfavorable. Follow the order in commentary-template.docx.

If something you need isn’t available, say so instead of estimating. Do not post anything to the ledger, and do not give tax or audit advice.

Files 4 files

  • commentary-template.docx
  • account-mapping.xlsx
  • february-commentary-approved.docx
  • march-budget-vs-actuals.xlsx

2. Try it on a real task

In your Variance review project, with your ledger connected and your templates added, Claude has the context it needs to work on your finance tasks.

A good first task can draw on these sources and be something you can easily check. For instance, after a month closes, you may need to explain the variances for a cost center. Try it on a month you’ve already closed, where you know the reason for each variance. Leave that month’s approved commentary out of the project for this test.

Open a chat in the project and send a message like this one. Change the month, cost center, and threshold to match yours.

Who it’s for, in what form

Draft the March variance commentary for Commercial operations, cost center 410. Our controller reviews it before Thursday’s staff meeting. Make it a doc I can share with the controller to edit.

Sources to use and cite

Build it from the budget-vs-actuals export in this project, in the order of our commentary template. Explain every variance over 10% or $10,000, and cite the export row for each figure.

Assumptions and gaps

Where the data doesn’t explain a variance, or the budget owner still has to confirm something, mark it “To confirm” instead of filling it in. List the assumptions you made at the end.

In your Variance review project

To get the same numbers as slides or a dashboard, change the sentence that asks for a doc. For a dashboard, also name your ledger as the source in place of the export.

  • Doc: choose a doc when a reviewer, such as your controller, will read the explanation closely and edit it.
  • Slides: choose slides when you will present the numbers.
  • Dashboard: choose a dashboard when the team checks the numbers through the close.
DocSlidesDashboard

Doc

Loading

Read and evaluate the commentary

Once Claude gives you a result, read and evaluate it before you use or share it. Ask Claude to cite its sources, so you can trace each point. Ask it to state its assumptions, so you can see where context may be missing. The message above asks for both.

Check the result in this order:

  1. Match the total to the export before you read any explanation. If the two differ, ask Claude which rows it added up.
  2. Compare each figure with the row it cites.
  3. Compare each explanation with the reason you already know.

When something is wrong, tell Claude in the same chat and ask it to correct the commentary.

Anthropic’s AI Fluency course calls this kind of evaluation discernment. You and your reviewer, such as your controller, sign off on the commentary.

Share the commentary with your team

Using Claude Docs, you can share and edit the commentary with your team directly in Claude. Other people can’t open the doc until you share it.

Once the figures match, click Share and give edit access to a reviewer, such as your controller. They can rewrite a line, or leave a comment for Claude with Send to Claude checked.

You share slides or a dashboard the same way. By default, a shared dashboard loads its data through each person’s own connections, so they need the ledger connected too. If your organization allows live sharing (beta) and you turn it on, everyone who can open the dashboard sees results from your connection, even without access to the ledger. That includes people who get access later. They can see everything a shared query returns, including data that isn’t on the page. They can also change a query’s parameters, and it still runs with your access. Check each chart’s query before you turn on live sharing.

Loading

The examples on this page use fictional companies, people, and figures.

3. Keep what worked for next time

Save the request as a skill, then put it on a schedule so a draft is ready after each close.

Turn the request into a skill

A skill lets you run the same request for any cost center.

  1. In the same chat, send a message like this one. It turns your conversation into a repeatable skill called variance-commentary.
  2. Save the skill when Claude finishes. If skills are off for you, keep your first message and reuse it instead.
  3. Test it once. In a new chat in the project, type /variance-commentary with the same cost center and month, and compare the two drafts.
  4. After the next close, add the new export and run the skill again.

Save this request as a skill called variance-commentary. It should ask which cost center, month, and export to use, and keep the rest of this request as it is. It should not send or post anything.

In the same chat
/variance-commentary
  1. Ask which cost center, month, and export to use.
  2. Explain every variance over 10% or $10,000, and cite the export row for each figure.
  3. Mark open items “To confirm,” and list assumptions at the end.
  4. Do not send or post anything.

Run the skill on a schedule

For tasks you do on a regular schedule, such as variance commentary or a flash report, you can have Claude run them as scheduled tasks. This one runs the variance-commentary skill from the last step on weekdays, when it finds a new export. Check each draft against its export before you share it.

Scheduled tasks run when no one is watching, and our safety guidance says not to schedule tasks that access sensitive files. Use this one only if your team doesn’t treat this export as sensitive. Otherwise, run /variance-commentary yourself after close.

To set it up, describe the task and how often it should run. Review what Claude proposes, then click Schedule. If Claude doesn’t propose a schedule, click Open Scheduled below, then New task, then Create with Claude. If a connector tool needs your approval during a run, the run may wait for your answer or finish without that tool. Change the folder and file names in the example to ones Claude can open through your connectors.

Scheduled

Open Scheduled

Post-close variance commentary

If a budget-vs-actuals export was added to the Close folder in SharePoint since 8:00 AM on the previous weekday, run /variance-commentary for cost center 410 and the month it covers, using that export. Make the draft a doc, in the order of commentary-template.docx. Do not send or post anything.

Active · Weekdays at 8:00 AM

Share the skill with FP&A

A skill packages your process, so others can run it on their own cost centers and get commentary in the same format.

  • To share it: on Team and Enterprise plans, you can share the skill unless sharing is off for your organization.
  • What colleagues can do: they can turn on and run a shared skill but can’t change it.

4. Where to go next