Loading

Getting started with Claude for HR

What Claude can do for HR teams, how to set it up with your policies and tools, and how to try a first task with your team.

10 minClaude

HR work applies the same policies and processes to many different people, and much of it is written work that has to be consistent from one person to the next. Claude can work from your own sources and follow the way your team does each task.

  • Get set up once: connectors to the apps you use, a project for your handbook and templates, and a set of HR skills.
  • Try a real task: a document you draft with Claude and finish with your team.
  • Keep what worked for next time: a skill your team can run again.

Decisions about people stay with you.

What Claude can do in your HR work

After you give Claude access to your HR tools and work, it can help you create:

  • Documents and decks from your own templates: such as an onboarding plan, a policy update, or a leadership readout.

  • Drafts you can finish with the people involved: a manager can edit the doc directly or leave a comment asking Claude to make the change.

  • Work that follows your policies and templates: a project can hold your files and instructions, such as your handbook and onboarding template.

  • Routine requests, saved for next time: such as a plan for each new hire or a quarterly survey readout, saved as a skill your team can run.

1. Get set up once

Setup takes a few minutes. Afterward, chats in your HR project start from your handbook and templates.

Connect Google Drive or Microsoft 365

A connector gives Claude access to a tool your team already uses, such as Google Drive. Claude can then search and read your policies and templates there, with the same permissions you have, so you don’t have to upload each file. Depending on your permission setting, Claude asks for your approval before an action such as changing a record. You can also browse all HR connectors.

Google Drive
The handbook, its addenda, and your onboarding template in Drive.
Connect
Microsoft 365
The same, if your policy library is in SharePoint or OneDrive.
Connect
Gusto
Headcount and people data for reports.
Connect
BambooHR
Employee records, time off, and reports.
Connect

Create a People team project

A project keeps the files and instructions you reuse in one place, and each chat you start there uses them. The example below is a project for your employee handbook. You could also make one for onboarding, a review cycle, or benefits enrollment.

  1. Open Projects and click New project.
  2. Name the project. If you see a Project coordinator switch, make sure it’s off so you can share the project with your team. Then click Create project.
  3. Add your own versions of the files shown below, or the closest files you have. Copy the instructions below into your project’s instructions, and change the details to match your team.
  4. From now on, start new chats about HR work in this project.

On Team and Enterprise plans you can share the project with your People partners, so everyone works from the same handbook and the same rules. Other members can’t see your chats in the project unless you share them. They can open its files, so leave out pay, health, and performance details about a person.

People team handbook

Instructions

Answer only from the documents in this project. Quote the section you used, with its heading. Say which employee group and location each answer applies to, and say plainly when the documents don’t cover something.

Keep the policy’s own wording on entitlements (“may,” “up to”). Do not recommend a decision about a person.

Files 4 files

  • employee-handbook-2026.pdf
  • uk-and-california-leave-addenda.pdf
  • onboarding-plan-template.docx
  • hiring-manager-notes.docx

Add the Human Resources plugin

A skill is a saved set of instructions for one task, such as your onboarding checklist. The Human Resources plugin adds a set of HR skills at once. Once you’ve added it, you can use these skills in any chat by typing / and the skill’s name. You can also customize the plugin so its skills follow your team’s process.

Human ResourcesStreamline people operations: recruiting, onboarding, performance reviews, compensation analysis, and policy guidance.
Add
/policy-lookupFind and explain company policies in plain language.
/onboardingGenerate an onboarding checklist and first-week plan for a new hire.

2. Try it on a real task

A good first task can be one you’ve done several times before, so you know what a good result looks like. For instance, when someone joins, you may need to build a first-week plan from your onboarding template and the hiring manager’s notes. The hiring manager will work from the plan, so try asking for a doc.

Open a chat in the project and send a message like this one. Change the role, location, and date to match your next hire or a recent one.

Who it’s for, in what form

Draft the first-week plan for our new Senior Data Engineer, who starts in London on Monday 21 September. Make it a doc I can share with the hiring manager to edit.

Sources to use and cite

Build it from our onboarding template and the hiring manager’s notes in this project, and use the leave addendum for London. Only name systems and people that appear in those files, and cite the files you used.

Assumptions and gaps

List any assumptions you made at the end. Where something is missing or the hiring manager still has to confirm it, say so in the plan instead of filling it in.

In your People team project

The plan opens beside the chat as a doc you can edit.

Loading

Read and evaluate the plan

Once Claude gives you a result, read and evaluate it before you use or share it. Ask Claude to cite its sources, so you can trace each point. Ask it to state its assumptions, so you can see where context may be missing. The message above asks for both.

Check the result in this order:

  1. Open each file the plan cites, and confirm that the dates, names, and systems match.
  2. Check that the plan uses the leave addendum for the hire’s location.
  3. Compare it with a plan you wrote for an earlier hire.
  4. Ask the hiring manager about each item marked “to confirm.”

When something is wrong, tell Claude in the same chat and ask it to correct the plan.

Anthropic’s AI Fluency course calls this kind of evaluation discernment. It helps you keep a high standard for work that affects people, and understand the plan well enough to explain it. Claude can prepare what a decision needs, and decisions about people stay with you.

Share the plan with your team

Using Claude Docs, you can share and edit with your team directly in Claude. Other people can’t open the plan until you share it.

Click Share, add others, such as the hiring manager, and give them edit access. They can edit the plan or leave a comment. To ask Claude for a change, reply to the comment with Send to Claude checked. Claude can then make the edit in the doc.

Loading

The examples on this page use fictional companies, people, and figures.

3. Keep what worked for next time

The next hire needs the same plan with different details, so save the request as a skill.

Save the request as a skill

  1. In the same chat, send a message like this one. It turns your conversation into a repeatable skill called first-week-plan.
  2. Save the skill when Claude finishes. If skills are off for you, keep your first message and reuse it instead.
  3. Test it once. In a new chat in the project, type /first-week-plan with the same details, and compare the two plans.
  4. For the next hire, replace the manager’s notes in the project, then type /first-week-plan and the details.

Turn this request into a skill called first-week-plan. It should ask for the new hire’s name, role, location, and start date, build the plan from our onboarding template, the hiring manager’s notes, and the leave addendum for that location, mark anything still to confirm, cite the files it used, and list assumptions at the end. It should not send invitations or messages.

In the same chat
/first-week-planDraft a new hire’s first-week plan from the team template.
  1. Ask for the new hire’s name, role, location, and start date.
  2. Build the plan from the onboarding template, the hiring manager’s notes, and the leave addendum for that location.
  3. Mark anything still to confirm, cite the files used, and list assumptions at the end.
  4. Create the plan as a doc. Do not send invitations or messages.

Share the skill with your team

On Team and Enterprise plans, unless skill sharing is off for your organization, you can share a skill with others, such as your People partners, or publish it to your organization if your admin allows it. Once partners turn the skill on, they can produce the plan the same way.

4. Where to go next