Loading

Getting started with Claude for legal

What Claude can do for legal teams, how to set it up with your playbook and tools, and how to try a first task with your team.

15 minClaude

Legal work depends on close reading and consistent positions, and the decision belongs to a lawyer. A large share of what reaches a legal team is routine, and it still takes time to read carefully.

Claude can do the first read. Working from your own playbook and documents, it can quote the text behind each finding and say when it finds nothing on a point, so more of your time can go to the questions that need judgment. With your playbook in place, you can run a review with your team and give the other reviewers the same process.

After you give Claude access to your legal tools and work, it can help you create:

  • First reviews against your own positions: such as an NDA, a vendor agreement, or a policy draft, with each clause quoted.

  • Reviews your team can question and correct: the deal owner can ask a question in a comment, and you can have Claude make the change.

  • Work that follows your playbook: a project can hold your files and instructions, such as standard positions and fallback clauses.

  • Routine reviews, saved for next time: such as a first review of an NDA or a vendor agreement, saved as a skill your team can run.

1. Get set up once

After setup, chats in your legal project start from your playbook, without you pasting anything in.

Connect Microsoft 365, iManage, or Ironclad

A connector gives Claude access to a tool your team already uses, such as your document system. Claude can then find and read the agreements it needs, so you don’t have to download and upload them first.

  • Add connectors: connect your document system first, then the place where your signed agreements are stored.
  • Permissions: in each connected tool, Claude works through your account, so it has the same access you do.
  • Approvals: depending on your permission setting, Claude asks for your approval before an action such as sending a document for signature.

The Claude for legal collection lists more, including NetDocuments.

Microsoft 365
Agreements and memos in SharePoint or OneDrive.
Connect
iManage
The same documents, if your team files them by matter in iManage.
Connect
Ironclad
Signed agreements, so Claude can find the NDA you already have with a company.
Connect
Docusign
Agreements your team has sent or signed in Docusign.
Connect

Put your playbook in a project

A project keeps the files and instructions you reuse in one place, and each chat you start there uses them. The example below is a project for your NDA playbook. You could also make one for another agreement type, a single matter, or a policy area such as privacy.

  1. Open Projects and click New project.
  2. Name the project. If you see a Project coordinator switch, make sure it’s off so you can share the project with your team. Then click Create project.
  3. Add your own versions of the files shown below, or the closest files you have. Copy the instructions below into your project’s instructions, and change the details to match your team.
  4. From now on, start new chats about NDA reviews in this project.

On Team and Enterprise plans, share the project with the other reviewers so the team works from the same files. Keep Can edit for the people who maintain the playbook, because editors can also change who has access. Everyone you share it with can open its files, so leave counterparty drafts out of them and attach each one to a chat. Under Anthropic’s commercial terms, customer content on those plans is not used to train its models by default.

NDA playbook

Instructions

We sign as the receiving party unless I say otherwise. Review only against the positions in nda-playbook-v3.docx, and read the whole agreement, schedules included, before you report anything.

If the agreement refers to a document you can’t open, name it. Do not state a legal conclusion the playbook doesn’t support.

Files 3 files

  • nda-playbook-v3.docx
  • form-nda.docx
  • fallback-clauses.docx

NDA triage and contract review are already written as skills in the Legal plugin. A skill teaches Claude to do one task your team’s way. Once you’ve added it, you can use these skills in any chat by typing / and the skill’s name. You can also customize the plugin so its skills follow your team’s process.

LegalSpeed up contract review, NDA triage, and compliance workflows for in-house legal teams. Draft legal briefs, organize precedent research, and manage institutional knowledge.
Add
/triage-ndaRapidly triage an incoming NDA and classify it as GREEN (likely standard), YELLOW (counsel review), or RED (full legal review).
/review-contractReview a contract against your organization’s negotiation playbook: flag deviations, generate redlines, provide business impact analysis.

Add Claude for Word

Your edits go back to the counterparty as tracked changes in a Word file. Claude for Word works in the open document. In tracked changes mode, each edit is a revision you can accept or reject in Word’s native review pane.

2. Try it on a real task

In your NDA playbook project, with your tools connected and your playbook added, Claude has the context it needs to work on your legal tasks.

A good first task can draw on these sources and be something you can easily check. For instance, when a counterparty sends an NDA, you may need to review it against your positions and send back a redline. Choose an NDA you negotiated recently, so you can compare the result with your own redline. Try asking for:

  • A review doc: your team, such as the deal owner, reads the recommendation and asks questions in comments.
  • A redline in Word: once you agree with the findings, open the counterparty’s draft in Word and ask for the edits there.

In the project, start a chat, attach the counterparty’s draft, and send a message like this one.

Review docRedline in Word

Review doc

The form, and the recommendation first

Review the attached counterparty NDA against the playbook in this project. Write the review as a doc the deal owner can ask questions in. Start it with a recommendation: sign as is, sign with changes, or escalate.

A quote and a section number to check

For each playbook position, cite the clause by quoting it with its section number, say whether the draft meets our position, and rate the risk high, medium, or low. Where it deviates, give our fallback wording and one plain-English line on what the clause means for the deal team.

What Claude could not find or decide

Where no clause addresses a position, write “no clause found” and name the sections you read. List what needs a lawyer’s decision. End with your sources and the assumptions you made.

In your NDA playbook project
Loading

Read and evaluate the review

Once Claude gives you a result, read and evaluate it before you use or share it. Ask Claude to cite its sources, so you can trace each point. Ask it to state its assumptions, so you can see where context may be missing. The message above asks for both.

Check the result in this order:

  1. Find each quoted clause in the draft, and confirm the wording and the section number.
  2. Where the review says “no clause found,” search the draft yourself.
  3. Compare the findings with your own redline from that negotiation.

When something is wrong, tell Claude in the same chat and ask it to correct the review.

Anthropic’s AI Fluency course calls this kind of evaluation discernment. Where the playbook is silent, the position is yours to set.

Share the review with your team

Using Claude Docs, you can share the review and edit it with your team directly in Claude. Other people can’t open the doc until you share it.

Click Share and give others edit access, such as the deal owner. To ask about a situation the review didn’t cover, they can select the text, click Comment, uncheck Send to Claude, and post a question for you. When the review needs a change, reply in the thread with Send to Claude checked and say what to change. Claude can then make the edit in the doc.

Loading

The examples on this page use fictional companies, people, and figures.

3. Keep what worked for next time

Save the review as a skill, then share it with your team.

Save the review as a skill

Skills encode workflows, so you can run similar tasks in the future using the same process. In this case, say you’ve reviewed an NDA against your playbook, and you followed up with Claude to adjust or correct the review to your standards. You can save that process as a skill, so Claude can apply the same steps to the next NDA.

The plugin’s /triage-nda sorts an NDA by how much review it needs. Your own skill runs your playbook’s steps.

  1. In the same chat, send a message like this one. It turns your conversation into a repeatable skill called nda-first-review.
  2. Save the skill when Claude finishes. If skills are off for you, keep your first message and reuse it instead.
  3. Test it once. In a new chat in the project, attach the same NDA, type /nda-first-review, and compare the two reviews.
  4. For the next NDA, do the same with the new draft.

Save the way you did this review as a skill named nda-first-review, so any reviewer on my team can run it on a new NDA. Keep every step and its order. The skill must never send, sign, or forward anything.

In the same chat
/nda-first-reviewReview an inbound NDA against the team playbook.
  1. Read the whole agreement, schedules included, as the receiving party.
  2. For each playbook position, quote the clause with its section number, say whether it meets the position, and rate the risk.
  3. For a deviation, give the fallback wording and one plain-English line for the deal team. For a gap, write “no clause found” and name the sections read.
  4. Start with a recommendation, list what needs a lawyer’s decision, and end with sources and assumptions.
  5. Create the review as a doc. Do not send, sign, or forward anything.

Share the skill with your team

A skill packages your process, so others can run it on their own NDAs and get reviews in the same format. On Team and Enterprise plans, unless skill sharing is off for your organization, share it with the other reviewers. Shared skills are view-only, so each reviewer who turns it on and types /nda-first-review runs the steps you wrote.

4. Where to go next