Loading

Getting started with Claude for marketing

What Claude can do for marketing teams, how to set it up with your brand and channel tools, and how to try a first task with your team.

15 minClaude

Marketing work mixes writing, design, and data. A launch needs copy, graphics, and a readout of the results.

Claude can help with each of these. With your brand guidelines and approved wording, it can draft copy and lay out designs in your brand. With your channel tools connected, it can build the readout. With that setup in place, you can finish a launch task with your team and reuse what worked.

What Claude can do in your marketing work

After you give Claude access to your marketing tools and work, it can help you create:

  • On-brand work in the format you need: such as launch graphics, a campaign brief, or a results deck, made to your brand guidelines.

  • Pieces your team can review in one place: others can edit the design directly or leave a comment asking Claude to make the change.

  • Work that follows your brand and approved wording: a project can hold your files and instructions, such as guidelines and approved claims.

  • Recurring reports, ready on time: such as a weekly channel readout or a monthly campaign report, saved as a skill or run on a schedule.

1. Get set up once

After setup, chats in your brand project include your brand guidelines and your approved lines, without you pasting anything in.

Connect HubSpot, Amplitude, and Google Drive

A connector gives Claude access to a tool your team already uses, such as HubSpot. Claude can then look up your channel numbers, so you don’t have to export and upload them first.

  • Add connectors: connect HubSpot and Amplitude first, then Google Drive.
  • Permissions: in each connected tool, Claude works through your account, so it has the same access you do.
  • Approvals: depending on your permission setting, Claude asks for your approval before an action such as saving a draft or changing a record. Scheduled tasks have their own approval mode, and a new one may be set to act without asking. After you create one, open it and check its mode.
HubSpot
Email results and campaign data for the launch readout.
Connect
Amplitude
Sign-ups and product numbers for the Monday readout.
Connect
Canva
Designs and templates your team keeps in Canva.
Connect
Google Drive
Past launch decks, published posts, and your metric definitions.
Connect

If your team uses other tools, browse all marketing connectors.

Create a brand project

A project keeps the files and instructions you reuse in one place, and each chat you start there uses them. The example below is a project for your brand. You could also make one for a single launch or a long-running campaign.

  1. Open Projects and click New project.
  2. Name the project. If you see a Project coordinator switch, make sure it’s off so you can share the project with your team. Then click Create project.
  3. Add your own versions of the files shown below, or the closest files you have. Mark the approved quote and numbers in the customer story. Copy the instructions below into your project’s instructions, and change the details to match your team.
  4. From now on, start new chats about launch work in this project.

On Team and Enterprise plans, you can share the project with your team, such as the channel leads, so they write from the same files. Everyone you share it with can open those files, so leave out anything embargoed that they shouldn’t see yet.

Brand voice

Instructions

Treat the brand guidelines as rules and use approved lines word for word. Take quotes, figures, and customer names only from the files in this project, and tell me when they don’t have what a piece needs.

Anything in a file marked DRAFT or EMBARGOED stays out of copy until I say it is public. Do not post or send anything.

Files 3 files

  • approved-lines.md
  • brand-guidelines.pdf
  • q2-customer-story.docx

Add the Marketing plugin

A brand review or a performance report follows the same steps each time. A skill is those steps written down for Claude. The Marketing plugin adds a set of marketing skills at once. Once you’ve added it, you can use these skills in any chat by typing / and the skill’s name. You can also customize the plugin so its skills follow your team’s process.

MarketingCreate content, plan campaigns, and analyze performance across marketing channels. Maintain brand voice consistency, track competitors, and report on what’s working.
Add
/brand-reviewReview content against your brand voice, style guide, and messaging pillars.
/performance-reportBuild a marketing performance report with key metrics, trend analysis, wins and misses, and prioritized recommendations.

2. Try it on a real task

In your brand project, with your tools connected and your files added, Claude has the context it needs to work on your marketing tasks.

A good first task can draw on your project files and be something you can easily check. For instance, try sending a message like the one below. It asks for a few designs for an upcoming launch that draw on your brand guidelines, customer quotes, and messaging. Change the formats and file names to match your launch.

You can use Claude Design in any chat with Claude. The design opens beside the chat as three artboards on one canvas.

Name each artboard you need

Lay out the launch graphics for our fall release as one design that follows our brand guidelines, with three artboards: a LinkedIn square, a LinkedIn wide image, and a US Letter one-pager for sales. I’ll share it with the brand lead and the growth lead for comments.

Say which wording is approved

Use the quote and numbers marked approved in q2-customer-story.docx, with the customer’s name and title, and the product line from approved-lines.md word for word. In your reply, cite the paragraph or line each one came from.

Ask which words are Claude’s own

List any assumptions you made, including any wording that is yours. Where an artboard needs something those files don’t have, say so on the artboard and leave the space empty.

In your Brand voice project
Loading

Read and evaluate the design

Once Claude gives you a result, read and evaluate it before you use or share it. Ask Claude to cite its sources, so you can trace each point. Ask it to state its assumptions, so you can see where context may be missing. The message above asks for both.

Check the result in this order:

  1. Compare each quote, number, and line with the file it came from, word for word.
  2. Read Claude’s list of its own wording, and get those words approved or replace them.

When something is wrong, tell Claude in the same chat and ask it to correct the design. In this example the headline isn’t an approved line, and the brand lead catches it in the film below.

Anthropic’s AI Fluency course calls this kind of evaluation discernment. A posted graphic is hard to correct, so check the design before you export. Your team decides what the company claims in public.

Share the design with your team

Using Claude Design, you can share a design and work on it with your team directly in Claude. Other people can’t open a design until you share it.

Click Share, add others, such as your brand lead and growth lead, and give them edit access. To leave a comment for Claude, click Comment, click the part of the design you mean, and write what you want changed. Make sure Send to Claude is checked and post it. If Claude doesn’t respond to a comment, paste it into the chat where you made the design.

Loading

The examples on this page use fictional companies, people, and figures.

3. Keep what worked for next time

Save the process as a skill, share it with your team, then put Monday’s channel readout on a schedule.

Save your launch design process as a skill

Say you’ve pulled from across your sources to make a launch design you’re happy with, and you followed up with Claude to adjust, review, or improve it to your standards. You can save that process as a skill, so Claude can apply the same steps the next time you make a launch design.

  1. In the same chat where you made the design, ask Claude to create a skill from the process, with a message like this one. It can turn your conversation into a repeatable skill, named something like launch-design-process.
  2. Save the skill when Claude finishes. If skills are off for you, keep your first message and reuse it instead.
  3. Test it once. In a new chat in the project, name the same launch, type /launch-design-process, and compare the two designs.
  4. For your next launch, name it in a new chat in the project and type /launch-design-process. Claude can apply the same process to the new launch.

Turn the process we followed for this design into a skill called launch-design-process. For any launch I name, it should lay out the artboards I ask for to our brand guidelines, and use the approved quotes, numbers, and product lines word for word. It should cite where each one came from, apply the corrections I gave you in this chat, and list any wording that is its own.

In the same chat
/launch-design-process
  1. Lay out the requested artboards to the brand guidelines.
  2. Use the approved quotes, numbers, and product lines word for word.
  3. Cite where each one came from.
  4. Apply the corrections from the first launch design.
  5. List any wording that is Claude’s own.

Share the skill with your team

A skill packages your process, so others can run it on their own launch work and get results in the same format. A shared skill is view-only, so your team, such as the channel leads, runs the process as you wrote it. On Team and Enterprise plans, unless skill sharing is off for your organization, you can share the skill with specific people, or publish it to the organization if your admin allows it. Each person you share it with turns it on before the first use.

Put Monday’s channel readout on a schedule

For tasks you do on a regular schedule, such as a weekly channel readout or a monthly campaign report, you can have Claude run them as scheduled tasks. Check the numbers against the reports before you present them.

To set it up, describe the task and how often it should run. Review what Claude proposes, then click Schedule. If Claude doesn’t propose a schedule, click Open Scheduled below, then New task, then Create with Claude. If a connector tool needs your approval during a run, the run may wait for your answer or finish without that tool. Change the folder and file names in the example to ones Claude can open through your connectors.

Scheduled

Open Scheduled

Monday channel readout

Compare last week’s email, paid, and organic numbers in HubSpot and Amplitude with the week before, using metric-definitions.md in the Marketing folder in Drive. Make slides for the growth meeting, label each number with the report it came from, and say what the data can’t explain. Do not post or send anything.

Active · Every Monday at 8:00 AM

4. Where to go next