Claude for nonprofits enhances mission-driven organizations with specialized capabilities, connecting to donor management platforms, foundation research databases, and collaboration tools while maintaining transparency and accountability. Learn more on the nonprofit solutions page(opens in new tab).
How to access nonprofit tools and features
Claude for nonprofits is available on the Team and Enterprise plans at nonprofit pricing. See current prices on the nonprofit solutions page(opens in new tab).
Both plans include access to the same models as our standard Team and Enterprise plans, with a minimum of 2 seats for teams under 150.
To get started, verify your nonprofit status through our partner Goodstack by completing this short form(opens in new tab). The verification process takes 2–3 minutes for Team plans. For Enterprise pricing, contact our sales team(opens in new tab).
Nonprofit operations and fundraising connectors
Claude connects to nonprofit platforms through the Model Context Protocol (MCP). Nonprofit connectors include:
- Benevity(opens in new tab): Access a database of validated nonprofits for cause discovery and research
- Blackbaud(opens in new tab): Connect to Raiser's Edge NXT for donor records, gift history, events, and personalized communications
- Candid(opens in new tab): Search nonprofits and foundations with detailed profiles, financials, and grant data
Additional connectors include Microsoft 365, Gmail, Google Drive, Asana, Slack, and HubSpot. Browse all available connectors in the connector directory(opens in new tab).
AI fluency for nonprofits
The AI fluency for nonprofits course(opens in new tab) covers responsible AI adoption, practical use examples, and organizational implementation guidance. Includes a shareable completion badge.
Common nonprofit use cases
Explore the use case library(opens in new tab) for inspiration, including:
- Program design and evaluation
- AI policy templates for your organization
- Data visualization and reporting
- Grant planning and donor communications
- Research and landscape analysis
Frequently asked questions
Who is eligible?
501(c)(3) organizations and their international equivalents, K–12 schools, and qualifying healthcare organizations.
Who is not eligible?
Government agencies, political campaigns, higher education institutions, and healthcare systems.
How does validation work?
We partner with Goodstack(opens in new tab) for nonprofit verification. Team plan validation takes 2–3 minutes. If you have issues with verification, contact Goodstack(opens in new tab).
Does my approval expire?
It can. If you don't yet have a Claude account with the email address you used for verification, create one within 30 days of your approval, or you'll need to apply again(opens in new tab). Teams already on nonprofit pricing aren't affected.
How long does the discount last?
The nonprofit discount remains active as long as your organization maintains its nonprofit status.
What if I already have a full-priced account?
Approval alone doesn't lower your price. On a Team plan, an owner also needs to apply nonprofit pricing(opens in new tab), signed in with the email address used for verification. If the person who verified isn't an owner, make them one first. For an Enterprise plan, or if you need help, reach out to our support team(opens in new tab).
Is my data used for training?
Note: By default, Anthropic does not use data from Team or Enterprise accounts to train models. Learn more at our Privacy Center(opens in new tab) and Trust Center(opens in new tab).
Can I get a tax exemption?
Submit your tax exemption certificate through support(opens in new tab) to receive a refund and apply the exemption to future invoices.
What about organizations with fewer than five employees?
The Team plan at nonprofit pricing has a minimum of 2 seats, so small organizations can use it too. Individual users can access Claude Pro at $20/month. Explore the AI fluency for nonprofits course(opens in new tab) and the use case library(opens in new tab) to get started.
What support and training is available?
Visit the use case library(opens in new tab) and help center(opens in new tab) for resources and guidance.
Troubleshooting
- Discount link not working: Once you're approved, apply nonprofit pricing(opens in new tab), signed in with the email address used for verification. If that doesn't work, clear your browser cache and try again in an incognito window, or contact support(opens in new tab).
- Team plan option greyed out: Make sure you're signed in to the correct account and have admin permissions
- Email domain questions: All team members don't need the same domain. Learn about allowed email domains(opens in new tab).
- Connecting tools: Learn how to browse and connect tools from the directory(opens in new tab).