In a sales week, time with customers is limited. Preparation, follow-up, and reporting take up much of the rest, and the information for them is spread across your calendar, email, and CRM.
Claude can connect to all three, so it can prepare that work for you and name the thread or record each point came from. It can also turn the same facts into decks and documents you finish with your team. With your tools connected, you can try it on a real task, then put the routine work on a schedule.
What Claude can do in your sales work
After you give Claude access to your sales tools and work, it can help you create:
Decks and documents built from your CRM: such as a territory review, an account plan, or a customer one-pager.
Work you can finish with your team: your manager or sales engineer can edit a slide or leave a comment asking Claude to make a change.
Work that uses your account history: a project can hold your files and instructions, such as stage definitions and past decks.
Prep that’s ready before your day starts: such as a brief for each call or a weekly pipeline summary, saved as a skill or run on a schedule.
1. Get set up once
Setup takes a few minutes. Afterward, chats in your territory project start from your past decks.
Connect your calendar, email, and CRM
A connector gives Claude access to a tool your team already uses, such as your calendar, email, or CRM. Claude can then search those apps and take actions in them for you, so you don’t have to copy details from one to another.
- Add connectors: connect your calendar and email first, then your CRM.
- Permissions: in each connected tool, Claude works through your account(opens in new tab), so it has the same access you do.
- Approvals: depending on your permission setting, Claude asks for your approval before an action such as saving a draft or changing a record. Scheduled tasks have their own approval mode, and a new one may be set to act without asking. After you create one, open it and check its mode.
If your team uses Outlook, connect Microsoft 365 for email and calendar. You can also browse all sales connectors(opens in new tab).
Add the Sales plugin
The Sales plugin adds ready-made skills for call prep, call summaries, pipeline reviews, and forecasts. A skill is a saved set of instructions for one task. Once you’ve added it, you can use these skills in any chat by typing / and the skill’s name. You can also customize the plugin(opens in new tab) so its skills follow your team’s process.
/call-prepPre-call brief for an upcoming meeting: attendees, account history, prior call context from transcripts, open opportunity status, and suggested discovery questions./call-summaryTurn a call transcript or call notes into a customer follow-up email draft, an internal chat summary, and proposed CRM updates.Create a project
A project brings together the files you use repeatedly and the instructions you want Claude to follow each time. Each chat you start in the project uses them, so you don’t have to attach or explain them again.
Set up a project for any sales work that relies on the same files and instructions. The example below is a territory project, and the same steps work for a key account, a product line, or renewals.
- Open Projects(opens in new tab) and click New project.
- Name the project. If you see a Project coordinator switch, make sure it’s off so you can share the project with your team. Then click Create project.
- Add your own versions of the files shown below, or the closest files you have. Copy the instructions below into your project’s instructions, and change the details to match your team.
- From now on, start new chats about your territory in this project.
On Team and Enterprise plans, you can share the territory project(opens in new tab) with your team. Everyone works from the same stage definitions, so a stage means the same thing in each deck your manager reviews. Sharing the project doesn’t share your chats in it. Your team can open its files, so leave out any customer file they shouldn’t see.
Enterprise West FY27
Instructions
State a fact or figure about an account only if it is in a project file, my email, or the CRM, and put the source and its date beside it. Mark anything else as unconfirmed.
Keep internal numbers such as pipeline coverage, deal size, forecast category, and discount limits out of anything a customer could read. Don’t send or update anything without asking me first.
Files 3 files
- stage-definitions-fy27.pdf
- q2-fy27-territory-review.pptx
- northfell-pilot-report.pdf
2. Try it on a real task
A good first task can be one you’ve done several times before, so you know what a good result looks like. For instance, at the end of a quarter, you may need to gather the facts and complete the analysis for a territory review. Try asking for:
- A review deck: others, such as your manager, can comment on each slide before the meeting.
- A customer one-pager: the customer gets a designed page made from the same account facts, with the internal numbers left out.
In your territory project, send a message like this one. Change the quarter, CRM, report names, and customer details to match yours.
Review deck
Prepare my Q3 territory review for Wednesday’s meeting with my manager and sales leadership. Make it a nine-slide deck my manager can edit, with no more than one chart per slide and a title that states the slide’s point.
Build it from the open-pipeline, closed-won, and closed-lost reports in Salesforce, and from last quarter’s deck and the stage definitions in this project. Take the Q4 plan from last quarter’s deck. Cite the report and its pull date in every footer.
On the Q4 coverage slide, show open pipeline against plan, and list the largest deals with stage, amount, next step, and a risk flag.
Put your assumptions on the last slide. Where a figure is missing or a deal has changed forecast category since last quarter, say so on the slide.
Customer one-pager
Northfell’s controller is taking our pilot to their CFO before the results review on October 13. Make a one-page design the controller can forward as a PDF, written for a CFO who has not been in our meetings.
Put the outcome in the headline. Then show three results with their numbers, the plan with dates and owners, the next step, and my contact details.
Take the results from the Northfell pilot report in this project, and the dates from my latest email thread with the controller. Name both at the foot of the page.
Leave out pipeline coverage, deal size, forecast category, discount limits, and other customers’ names. Leave out price as well. In your reply, tell me what I should confirm before I send it.
Read and evaluate the deck
Once Claude gives you a result, read and evaluate it before you use or share it. Ask Claude to cite its sources, so you can trace each point. Ask it to state its assumptions, so you can see where context may be missing. The message above asks for both.
Check the result in this order:
- Pipeline numbers change from day to day, so start with the pull date in each footer. Ask Claude to pull the report again if deals have changed since that date.
- Compare the totals, stages, and risk flags with your CRM and your own view of each deal.
- Before anything reaches a customer, read it for internal numbers such as pipeline coverage or deal size, and remove any you find.
When something is wrong, tell Claude in the same chat and ask it to correct the deck.
Anthropic’s AI Fluency course(opens in new tab) calls this kind of evaluation discernment. Any price or commitment you give a customer is your decision.
Share the deck with your team
Using Claude Slides, you can share and edit a deck with your team directly in Claude. Other people can’t open a new deck(opens in new tab) until you share it.
Click Share, add others, such as your manager and your sales engineer, and give them edit access. Each of them can change a slide themselves or leave a comment asking Claude to make a change. If Claude doesn’t respond to a comment, paste it into the chat where you built the deck.
Send the one-pager to the customer
A PDF works for any customer. Export the one-pager as a PDF and attach the file to your email. Your organization’s settings decide whether decks and designs can be shared with people outside it(opens in new tab). Anyone you invite by email also needs a Claude account.
The examples on this page use fictional companies, people, and figures.
3. Keep what worked for next time
Save the review request as a skill, then put call briefs on a schedule.
Save the review request as a skill
Saved as a skill, the request that built this deck can build next quarter’s deck too.
- In the chat where you built the deck, send a message like this one. It turns your conversation into a repeatable skill called territory-review.
- Save the skill when Claude finishes. If skills are off for you, keep your first message and reuse it instead.
- Test it once. In a new chat in the project, type /territory-review, name the same quarter, and compare the two decks.
- Next quarter, type /territory-review in the project and name the quarter.
Save the way we built this deck as a skill named territory-review. It should ask which quarter to cover, use the same Salesforce reports and stage definitions, cite the report and its pull date in every footer, and end with a slide of assumptions.
- Ask which quarter to cover.
- Use the same Salesforce reports and stage definitions.
- Cite the report and its pull date in every footer.
- End with a slide of assumptions.
Share the skill with your team
A skill packages your process, so others can run it on their own territories and get decks in the same format. On Team and Enterprise plans, unless skill sharing is off for your organization, share the skill(opens in new tab) with your team. Each person turns it on before the first use.
Put call briefs on a schedule
For tasks you do on a regular schedule, such as call briefs each morning or a weekly pipeline summary, you can have Claude run them as scheduled tasks(opens in new tab). Ask for the day’s briefs in a chat first. When they read the way you want, set the same request up as a task like this one. Check a point against its source before you use it on a call.
To set it up, describe the task and how often it should run. Review what Claude proposes, then click Schedule. If Claude doesn’t propose a schedule, click Open Scheduled below, then New task, then Create with Claude. If a connector tool needs your approval during a run, the run may wait for your answer or finish without that tool.
Scheduled
Open ScheduledWeekday call briefs
Write a brief for each meeting on my calendar today with anyone outside my company. Say who is attending, how our last email thread ended, and which opportunities are open in Salesforce, and name the source of each point. Put the briefs in one doc. Don’t send or schedule anything.
Active · Weekdays at 7:30 AM
4. Where to go next
- Prepare for sales deals(opens in new tab): details on comparable opportunities from your CRM, ready before a sales conversation.
- Create a sales proposal presentation(opens in new tab): a client proposal deck that you refine with Claude.
- Research any account before the first call(opens in new tab): a video walkthrough of one sales task, from the account brief to the write-up after the call.