Loading

Getting started with Claude Tag

Add Claude to a channel in a team workspace like Slack and it can keep up with your whole team in real time. No more switching back and forth to your Claude chat window, or copying and pasting to give Claude all the context it needs. With Claude Tag, it’s already in your team’s workspace following along.

3 minClaude Tag
Loading

Getting started with Claude Tag · 3 min

Claude can now work with your whole team, right where you're already working. Add Claude to a channel in a team workspace like Slack and it can keep up with your whole team in real time. No more switching back and forth to your Claude chat window, or copy and pasting to give Claude all the context it needs. With Claude Tag, it's already in your team's workspace following along.

And you can ask it to do complex tasks right from the channel like: “Compile a list of outstanding action items for this week. Check the threads from the last three days in this channel, our meeting notes in Google Drive, and our open Asana tasks.”

Claude Tag can sift through everything you give it access to. Chat history, shared documents, even your team's connectors and tools. It can quickly answer questions and compile information from multiple sources, as well as flag issues, draft entire documents, and even make updates and changes right in your team's tools. It works from its own accounts, logging every change, and who asked for it. It can also access individual tools and respond on your behalf when it makes sense, asking for permission every time.

Claude Tag was built for collaboration. Anyone in a channel can build on an existing request, or give Claude something new to tackle. Claude breaks tasks down into steps so everyone can see its progress as it works. And it can keep going while you move on to other priorities. And will let you know when it's done, or when a decision needs your input. You can check in and follow up from any device your workspace is connected to.

As Claude follows along in a channel, it can remember important details and save any instructions you give it. Tell Claude something like, “Remember for this channel: include links directly to the source information in the event spreadsheet when answering questions.” Claude will save that instruction so you don't have to explain the same things to it over and over again. Anyone can read and update its memory by tagging Claude in the channel. Claude will learn your team's styles and preferences so you can give it harder tasks over time.

You can also direct Claude to docs like style guides and checklists to cross-reference. If you update the checklist later, Claude will stay up to date by default.

Claude Tag is available for Team and Enterprise accounts. It was designed with organizations in mind, giving you full control over how much access it has to sensitive data and tools. You can decide what it works on, how often it chimes in, and how much it can do on its own in each individual channel you add it to. You can give it access to information and data from other public channels, while DMs and private channels stay private.

Tag Claude in on your team's next task so you can all go focus on something else.