Loading

How to build a plugin from scratch in Claude

Build a Claude plugin from scratch to encode your team's workflows, institutional knowledge, and tool connections into a repeatable, shareable process.

15 minClaude Cowork

A plugin is a group of files that can teach Claude how to do a specific job — encoding your methodology, your workflows, your tool connections.

Anthropic publishes pre-built plugins for common roles like Sales, Finance, and Legal. Customizing those with your company's context can help tailor the plugin to your needs. Building from scratch is for when your team has workflows, processes, or institutional knowledge that existing plugins don't cover.

To learn more about adding and using plugins, see Use plugins in Claude.

Why build from scratch

  • Your workflow doesn't map to an existing plugin. Your workflow has specifics that an existing plugin doesn't cover, and customizing one doesn't close the gap.
  • You want to encode institutional knowledge for your team. The way your team actually does things — your standards, your judgment calls, your process docs — packaged so everyone works from the same playbook.
  • You need Claude to coordinate across your tools. Your workflow pulls from a particular combination of data sources, applies particular criteria, and produces a particular deliverable.

What's inside a plugin

A plugin can include a few types of components. Claude builds the right combination based on what you describe.

Skills — the knowledge and workflows that shape how Claude works.

A skill might be a few lines describing a formatting preference, a detailed methodology covering your full review framework, or a structured workflow you trigger by typing / in your prompt. Claude reads each skill's description and draws on it when it matches what you're working on — or you invoke it directly from the slash menu.

Skills can carry supporting reference documents — playbooks, compliance frameworks, pricing matrices — that Claude loads when relevant. They can accept inputs, so /close-package North America and /close-package Europe run the same process with different scope. Recurring skills can run as scheduled tasks with your criteria applied each time, and skills can chain to each other, where the output of one feeds the next.

Connectors — link Claude to your tools.

A plugin works without connectors — you can upload data manually or describe the situation — but connected tools let Claude pull what it needs mid-workflow and write results back.

You can direct Claude to search broadly across a connected tool or look in a specific place, depending on what the workflow needs.

Sub-agents — specialized helpers for complex tasks.

One agent might research a company while another pulls data from your CRM and a third scans Slack for context. They can run in parallel or in sequence, each with its own focus and fresh context window.

How to create a plugin

Understanding the components within a plugin can give you a framework for what to share while building one: your knowledge, judgment calls, and repeatable tasks become skills, your data sources become connectors. If you have existing documents or examples of deliverables you've been happy with, share them — Claude maps it to the relevant parts of the plugin.

Select Customize > Plugins > Add > Create with Claude. It starts a conversation with a request already filled in. Describe the plugin you want to build. Even a sentence is enough to start.

A prompt in Claude describing a plugin to build for a procurement team

A simpler start works too — Claude will follow up with questions about your workflow, your tools, your standards, and how you handle edge cases.

I need a plugin for our customer success team

When Claude finishes, it shows the plugin as a file card. Select Save plugin to add it to your account.

What changes with a plugin

With detailed instructions, Claude can handle many of these workflows. A plugin packages them into skills anyone on the team can run.

Finance

Here's our P&L. Materiality threshold is $25K. Decompose by price, volume, and mix. Check these GL accounts against the subledger. Format the JE with debits on top.

Without a plugin: Claude can handle it, but restating your full close methodology every session is overhead that compounds, and the output might vary depending on who's giving Claude the instructions.

/monthly-close North America

With your plugin: Skills load your chart of accounts, materiality thresholds, close calendar, and narrative standards. Connectors pull from your data warehouse. The skill runs the full process — a new analyst runs it and gets consistent rigor.

Sales

Pull usage data for Meridian Health from our analytics dashboard. Check for support escalations in the last 90 days. Compare their current contract against our pricing tiers. Score the renewal risk and flag expansion opportunities.

Without a plugin: You're directing Claude to each source, restating your scoring criteria, and specifying the output format every time.

/renewal-score Meridian Health

With your plugin: Skills hold your scoring criteria and competitive positioning. Connectors pull from your CRM and analytics dashboard. Claude scores the account and flags expansion opportunities — consistent quality whether a senior rep or a new hire runs it.

Review this vendor agreement. Our standard on indemnification is capped at 2x contract value. Flag auto-renewals over 12 months. Use GREEN/YELLOW/RED.

Without a plugin: This prompt covers a few checks on one contract. A full review applies dozens of standard positions across every clause type, and you'd need to restate all of them for each new agreement.

/due-diligence

With your plugin: Skills hold your standard positions across every clause type and your severity classifications. A connector accesses the data room. Claude reviews every document against your playbook and produces a risk-rated summary.

Refining your plugin

  • Use it on real work and refine as you go. If you run a skill and something's off — a step is missing, the criteria need adjusting, the output format isn't right — tell Claude and it can update the plugin for you to save again. Looking through the files after Claude builds them can also help spot gaps early.
  • Show Claude the deliverable. Upload an example or point Claude to one in a connected drive. Claude picks up the structure, emphasis, and formatting directly.
  • Keep skills focused. Claude composes multiple skills when a task spans several areas, and focused skills with specific descriptions tend to activate more reliably than broad ones. If a skill isn't loading when you expect, its description is likely too vague — structure it as what it does, when to use it, what it covers.
  • Consider sub-agents for multi-source or long-running tasks. If a workflow pulls from several tools at once, or if a task regularly hits context limits from processing too much in one pass, sub-agents let Claude split the work across separate context windows.

Things to know

  • Plugins work across Claude. Your plugin's skills are available in conversations, in tasks, and in Claude Code.
  • Plugins you add are saved to your account. Plugins you add in Claude on the web or in Claude Desktop are saved to your account, so they follow you to Claude Code as well. Plugins your organization distributes work differently: they usually come from a private marketplace your admin manages, and an admin can make a plugin available for people to install or have it installed by default.
  • Sharing with teammates isn't automatic, but you have options. You can share a plugin as a .plugin file, host it on GitHub so teammates can get your updates, or have an admin provision it across your org. On Team and Enterprise plans, you can also select Share to give it to specific people. Learn more about sharing plugins.
  • Skills and connectors can also live outside plugins. If you have personal context that applies across everything you do in Claude — not tied to one plugin — you can add a skill or a connector by itself.

Plugins are available to all paid plans (Pro, Max, Ultra, Team, Enterprise). Browse available plugins.

Learn more