Loading

How to choose between Claude's Voice Mode and Dictation

Understand when to choose voice mode versus dictation while working with Claude.

6 minClaude

Some problems you can't just talk your way through on your own. You keep circling the same few options. You can't read what someone actually meant. You know something's off but not where. Those are the moments to think out loud with a partner sharp enough to keep up and push back instead of just nodding along. That's voice mode.

Most of the time, though, you already know what you want to say or do, and want to get it done efficiently without reaching for the keyboard. That's dictation.

Claude gives you both, and they're built for different moments. This guide is about telling them apart: dictation gets your words down; voice mode helps you work out what you think.

Dictation: typing with your voice

Dictation is like typing with your voice. You speak, your words become text in the message box, and Claude replies in text the way it always does. It swaps your keyboard for your voice; everything else about the conversation stays the same.

On your computer, you press the mic, speak, and send when you're ready. On your phone, you tap the mic, speak, and tap the arrow to send. Where the app offers hold to talk, you can also hold the mic while you talk and let go to send.

Voice mode: a spoken conversation

Voice mode is a spoken conversation. You talk, Claude talks back, without ever needing to use the keyboard. You can interrupt Claude mid-sentence when it's heading somewhere you didn't intend. You can ask the next question the moment it occurs to you, the way you would with a person.

At a glance

Loading

When to reach for which

Start from where you are: if you already know what you want to say or do, use dictation. If you're trying to figure something out or practice, that's voice mode.

Voice mode

Thinking and deciding

  • Think something through. Surface your ideas out loud. Claude follows the whole conversation and asks questions that show you what you're missing. Useful in scenarios like weighing a job offer, a business plan, or a decision you can't settle.
  • Capture your thoughts before they fade. Talk through what happened in a meeting as it comes back to you, and Claude keeps track of the pieces. The conversation saves like any chat, so you can ask for the decisions and action items later as text.

Practicing and learning

  • Prepare for an interview, a negotiation, or a hard conversation. Ask Claude to play the other side and throw you follow-up questions you didn't prepare for.
  • Practice a language. You can hear how something is pronounced and try it yourself in a real back-and-forth. Voice mode works in many languages beyond English.

Working with your email, documents, and tools

  • Work through a dense document. Add the doc into the conversation and ask your way through it, from what it says to what's missing to where you'd push back.
  • Prepare for a customer call. Ask Claude to brief you from your calendar and CRM. Afterward, talk through how the call went and have Claude draft the notes.

Dictation

  • You have a long, messy request in your head. Speaking is faster than typing, and Claude can understand even rough phrasing.
  • You need to look over your prompt before it goes to Claude. Your speech becomes text in the message box, where you can edit it before sending.
  • You want the response back as text. Work with a plan, a table, or a draft more easily where you can see, copy, or edit it.

Voice mode features

If you tried voice mode early on, here's what's different:

  • It keeps up with harder questions: On paid plans, voice conversations can now run on more capable Claude models, Opus and Sonnet, in addition to our quicker model, Haiku. You can also switch models mid-conversation as things get more complex using the model picker. The model you already use for text carries over to voice.
  • It can reach your daily tools, mid-conversation: On paid plans, Claude can now pull from your connected apps (email, calendar, docs, Slack) without you leaving the conversation. (Searching the web is not new; voice could already do that.) Ask it to catch you up on today's email while you make coffee.
  • It speaks many more languages (in beta for languages beyond English): Pick your language in settings, or prompt Claude to make the switch. Claude doesn't detect your language automatically.
  • It remembers: Voice conversations are saved like any other chat, and Claude can draw on memory and your past conversations, so you can pick up where you left off.

Voice mode settings

Voice mode has a few settings of its own:

  • Select Claude's listening mode: Go hands-free so Claude listens the whole time and you can speak whenever a thought arrives. Or, in the iOS and Android apps, select push-to-talk so Claude hears you only while you hold the button; letting go sends what you said.
  • Change Claude's language: Voice conversations work in many languages beyond English (in beta). Claude doesn't detect your language automatically, so choose it before you start.
  • Pick the voice Claude speaks with: Choose the one you like from several options.
  • Choose the model behind the conversation (paid plans): Your usual chat model carries over as the default, and you can switch to a more capable model when the conversation calls for it.

Using them together

You can start in one and finish in the other. Think something through in voice mode on a walk, and when you've made up your mind, ask Claude to sum up the plan. The conversation is saved like any other chat, so everything you talked through is there as text when you come back to it. Open it again at your desk and dictate the follow-up.

A few things to know

  • Voice mode is available on every plan. It's built first for your phone (iOS and Android) and is also available on the web and in the desktop app.
  • In voice mode, paid plans include more capable models and tool connections.
  • In a voice mode conversation, you can mute the mic whenever you don't want Claude listening.
  • Dictation is available on the web, mobile, and desktop app. It understands many languages as well.

For more on voice mode, the help center article covers settings and getting set up.

Get started

Next time you're about to type a long message to Claude, try using dictation to speak it instead. And next time you catch yourself wishing you could talk something through, open voice mode and think out loud. If you're unsure which one to use, think about what sort of output you want back. If it's text you can read and reuse, that's dictation. If it's a conversation, that's voice mode. Either way, Claude keeps up as you do your best thinking.