Loading

How to create a skill with Claude through conversation

Learn how to create Claude Skills through natural conversation by describing workflows and having Claude structure them into reusable formats.

6 minClaude
Loading

With Skills, you are able to teach Claude specific workflows, tools, and processes. By creating a skill, you're giving Claude a playbook it can reference whenever you need a particular type of help—whether that's generating reports in your company's format, cleaning and using data the way you normally do, or pulling and analyzing CRM data your way.

There are two paths for creating skills. You can create skills by writing the files yourself for full control over structure and implementation. See How to create custom skills and Skills authoring best practices for that approach.

This guide focuses on the other path: creating skills through conversation with Claude. You describe your process naturally, and Claude handles the formatting and structure. This approach makes Skills accessible to anyone, regardless of technical background.

New to skills? See What are Skills and Skills user guide to get started learning about Skills.

Creating a skill through conversation

Creating a skill with Claude means having a conversation where you explain your approach and share any materials you want included. Claude translates this into a properly formatted skill that can work in future chats.

1. Start a conversation

Open a new chat and say something like "I want to create a skill for quarterly business reviews" or "I need a skill that knows how to analyze customer feedback."

If you have materials that show your approach—templates you use, examples of work you're proud of, brand guidelines you follow, data files you reference—upload them. You can also mention any connected tools Claude should use. If you are unsure of what else to include, ask Claude for guidance.

2. Answer Claude's questions

Claude will ask about your process. Provide enough detail that someone capable but unfamiliar could follow your approach.

You'll get questions about concrete usage ("Can you give examples of when you'd use this skill?") or about your process ("What makes output good for this type of work?").

3. Claude builds the Skill

If you open the steps Claude took, you will see it load a skill-creator skill to follow best practices in creating a properly structured skill. Claude will create a SKILL.md file (the instruction file every skill needs), organize any materials you've provided, and generate code for operations you've described that need to happen consistently. Claude then packages everything into a skill file.

4. Save and test the skill

Save the skill file that Claude creates. In your skills, you can see the skills you have and add or remove them as needed.

Try using your skill by describing a task the skill should address. See if Claude recognizes the situation (open the steps Claude took and look for one that loads the skill) and whether it produces the expected outcome. If something's off, ask Claude to update the skill with your desired changes. Repeat this process until your skill works effectively.

Skills you can build

You can build skills for a range of tasks. Skills can capture how your organization works, enable specialized expertise you don't personally have, or work together to handle complex workflows.

  • CRM automation skill: creates contacts, updates opportunities, maintains data standards to eliminate repetitive entry
  • Legal contract review skill: evaluates agreements against standard terms, identifies risky clauses, suggests protective language
  • Sprint planning skill: calculates team velocity, estimates work accounting for patterns, allocates capacity, generates planning docs
  • SEO content skill: analyzes opportunities, structures for search intent, optimizes while maintaining brand voice
  • Music composition skill: creates original tracks with realistic instruments, applies genre conventions, exports for production
  • Report automation skill: gathers monthly data, applies calculations, generates visualizations, formats in template, distributes to stakeholders
  • Skill reviewer skill: evaluates another skill's effectiveness, suggests improvements to instructions, identifies missing edge cases, recommends structure changes

What you can include within a skill

Skills bundle three types of content together—instructions, reference materials, and scripts. Knowing these components helps you articulate what you need when creating a skill with Claude.

The my-skill-name folder with SKILL.md and the scripts, references and assets folders, beside an example SKILL.md template.

Instructions

Every skill needs a SKILL.md file that explains your process. When asking Claude to create a skill, describe your process for Claude to structure it into proper instructions. At the top of your SKILL.md file, will be the skill's name and what it does. Claude scans this information first to decide whether or not to load and use the full skill during your conversations. Below that are clear instructions on how to do the task.

Reference materials and assets

Sometimes instructions alone aren't enough and Claude needs actual files to reference or use in the output. To include these, upload any relevant files or information when creating your Skill. Claude determines whether to embed guidance in the SKILL.md instructions or bundle it as a reference file.

  • Brand assets: font files, logos, color palettes, design templates
  • Reference documents: policy guides, workflow procedures, database schemas
  • Templates: spreadsheet with formulas, presentation layouts, document styles
  • Data files: CSV lookup tables, JSON configurations, pricing databases
  • Media files: audio samples, images, video clips

Scripts

These are executable code files that Claude can run to handle complex operations more reliably than instructions alone. You don't need to write these yourself. When you describe tasks that need scripts, Claude recognizes them and creates the code automatically. Examples include:

  • Data work for tasks like cleaning data, running calculations, and creating charts or dashboards
  • Document work to handle file processing tasks like batch editing and applying formatting
  • Integrations to connect your skill to other tools you use, such fetching data from external sources
  • Media processing to transform images, edit videos, and generate audio

Additional Resources

Getting started

Going deeper