In Claude(opens in new tab), a plugin(opens in new tab) bundles the skills(opens in new tab) and connectors(opens in new tab) for a role into a single package. Anthropic publishes pre-built plugins(opens in new tab) for roles like Sales, Finance, Legal, and Marketing, each with skills for that role's common workflows.
Out of the box, those skills are generic templates. Customizing a plugin rewrites them with your team's tools, standards, and reference material, so the same skills produce work that matches how your team does it. Browse all plugins →(opens in new tab)
If you're new to Claude, /setup-claude(opens in new tab) walks you through setting up your first plugin and connectors. See Get started in three steps(opens in new tab).
Start a customize session
Open your plugins(opens in new tab), select the plugin, and choose Edit with Claude from its menu.
Claude looks through your connected tools — Slack, email, Drive — for signs of which systems your team uses, then asks you questions to confirm what it found and fill in what it couldn't. Once you answer, Claude rewrites the plugin's skills to reference your tools, adds the matching connectors, and packages the result for you to save.
The questions depend on the plugin and what's already in your workspace, so treat the session as a conversation — answer what's asked, and add anything else Claude should know about how your team works.
What to give Claude
Claude will ask which tools you use, and leave room for anything else. The tool answers wire the plugin to the right connectors; the anything else is where you describe how your team actually works.
- Your tools. Pre-built skills reference tools generically — the CRM, the data warehouse. Naming yours maps each skill to the right connector, so
/variance-analysisqueries Snowflake and/call-prepreads from Salesforce(opens in new tab) without asking. If a connector you name isn't enabled yet, Claude lists it for you to connect later. - How your team works. The defaults and standards a new teammate would need to know — what you call things, what counts as done, when something gets escalated. The role examples below show what this looks like for each plugin.
- Reference documents. Point Claude at examples of finished work — last quarter's close package, a brand guide, a redline that landed, your memo template. Claude reads them and writes the relevant patterns into the plugin's skills, so future output matches your formats.
Review what Claude built
When the session finishes, Claude shows a summary of what changed and the plugin as a file card in the conversation. A plugin is a folder of plain-text instruction files, and you can click through any of them to read exactly what a skill will do.
Click Save plugin to add it to your account. From here, editing is the same as customizing: open a session with the plugin and tell Claude what to change.
Keep improving it
You don't need to cover everything in the first pass. Run a skill, and when you spot something to adjust — a step to add, a format to match more closely — tell Claude in the same session: add this to the plugin so it's right next time. Claude updates the skill, and you save the plugin again to keep the change.
To see what's still generic, start another customize session and ask: what placeholders are left in this plugin?
Examples by role
Each role below shows the same three inputs — tools, how the team works, reference documents — and what the plugin's skills do once they're in place.
Sales
Connect: your CRM (like HubSpot(opens in new tab) or Salesforce(opens in new tab)) and call-recording tool.
Share: your qualification framework, deal stages, and competitive positioning.
Reference: proposals and outreach that landed well.
Result:
/call-prepnow produces briefs using your framework and recent call context./forecastnow weights pipeline by your stage probabilities.
Finance
Connect: your ERP or data warehouse.
Share: your chart of accounts, materiality thresholds, and close calendar.
Reference: last period's close package and your memo template.
Result:
/variance-analysisnow decomposes by your drivers and flags what crosses your thresholds./reconciliationnow produces workpapers in your format.
Legal
Connect: your document store.
Share: your standard positions by clause type — what's acceptable, what's negotiated, what's escalated.
Reference: past redlines and your fallback clause library.
Result:
/review-contractnow flags deviations against your positions with your severity labels./triage-ndanow screens against your defaults for term, jurisdiction, and carveouts.
Marketing
Connect: your CMS and analytics.
Share: your audience segments, channel mix, and style guide.
Reference: brand guidelines and past campaigns that performed.
Result:
/campaign-plannow builds briefs for your audiences and channels./draft-contentnow writes in your voice for your formats.
Share with your team
The customize session ends with a packaged .plugin file you can pass around.
- Send the file — teammates select
Add›Upload pluginon the plugins page(opens in new tab). - Host on GitHub — push the plugin folder to a repo that is set up as a marketplace. Teammates add that marketplace, add the plugin from it, and can check for updates after you push.
- Hand it to your admin — an admin can add the plugin for your organization and, on Enterprise plans, give it to one group, so everyone in that department gets the same pre-configured version. See Manage plugins for your organization(opens in new tab).
Things to note
- Plugins you add in Claude on the web or in Claude Desktop are saved to your account, not to your computer. If Claude tells you that customizing is only available in the desktop app, start the session there.
- Plugins can come from a few places: Anthropic's pre-built set, ones you add or build, and ones your organization provisions. The first two are yours to edit. You can't edit a plugin your organization manages or one a teammate shared with you.
- Skills and connectors also exist outside plugins. A standalone skill you add is available in every session, with or without a plugin.
Learn more
- Customize Claude for the work you do(opens in new tab) — connectors, skills, instructions, and plugins together.
- Get started in three steps(opens in new tab) — add your first plugin with
/setup-claude. - Build a plugin from scratch(opens in new tab) — when the pre-built plugins don't cover your workflow.
- Use plugins in Claude(opens in new tab) — add, turn on, and manage plugins.