The Small Business plugin(opens in new tab) puts Claude(opens in new tab) to work across the tools you already use — your accounting, payments, CRM, design, contracts, email, files, and calendar. You describe the job in plain English, and Claude reads the data, does the work, and shows you the result before anything sends, posts, or pays.
Running the plugin well is an act of delegation, in two moves: you put the job into plain words so Claude picks the right skill for it, and you stay involved while the work happens, reading what Claude stages before anything goes out. Claude works as a collaborator you direct: it brings the capability, and the intent and the judgment calls stay with you.
Install and run the plugin
You'll need a Pro, Max, Ultra, Team, or Enterprise plan. You can add the plugin in Claude on the web or in the Claude desktop app(opens in new tab).
- Open Claude and select Customize in the left sidebar, then Plugins.
- Open Discover.
- Select Small Business, then Add.
- Connect your tools when asked.
After you add the plugin, you'll have all of the skills(opens in new tab) listed below available. To tailor the plugin to your business and workflow, see the Customize the plugin for your business section of this guide.
To run a skill:
- Type
/in the chat bar and pick it from the list, or - Describe the job in plain English and Claude picks the skill that fits.
Either way, Claude follows the skill's instructions for that task. To learn more, see What are skills(opens in new tab) and Use plugins in Claude(opens in new tab).
What's in the plugin
A plugin(opens in new tab) bundles a set of skills(opens in new tab) and the connectors they read from. Each skill is a set of instructions for a specific task. With the plugin installed, Claude already knows the steps for a range of tasks, so when you prompt for one it only has to be a few words.
Some skills in this plugin run a few of the others in sequence, asking for your decision between steps, so a bigger job is still one ask. The table lists each skill, what it does, and the tools it reads from
| Skill | What it does | Tools it uses |
|---|---|---|
| Set up the plugin | ||
smb-onboard | The setup skill. Asks about your business, helps you connect your tools, and saves your context so every other skill knows it. | All connectors |
| Extend beyond what's available | ||
build-connector | Connects Claude to a tool that doesn't have an official connector yet. | Claude connector directory, Zapier |
build-agent | Turns a task you keep doing by hand into a skill you can run by name or on a schedule. | Native |
| Run the business | ||
/pay-the-bills | Codes your bills, checks you have the cash, and lines up the payment run for your OK.Runs ap-processor cash-flow-snapshot month-end-prep | Expensify, Gmail, Gusto, Intuit QuickBooks, MYOB, NetSuite, Notion, PayPal, Ramp, Shopify, Square, Stripe, Xero, Zoho Books |
/restock | Figures out what to reorder, drafts the purchase orders and supplier emails, and logs them in your books.Runs inventory-planner ap-processor | Expensify, Gmail, Google Calendar, Intuit QuickBooks, NetSuite, Notion, Ramp, Shopify, Square, Xero, Zoho Books |
/report-pack | Runs your saved reports on a schedule and adds a quick business snapshot for context.Runs report-builder business-pulse | Any data source |
/monday-brief | One page to start the week: cash, sales, pipeline, your calendar, and the one thing that most needs you.Runs business-pulse report-builder | Docusign, Expensify, Gmail, Google Calendar, Google Drive, Gusto, HubSpot, Intuit QuickBooks, MYOB, NetSuite, PayPal, Ramp, RingEX Chat, Shopify, Slack, Square, Stripe, TikTok Ads, Xero, Zoho Books, Zoho Desk |
/close-month | Closes your books, updates your cash forecast, and writes the close packet for your accountant.Runs month-end-prep cash-flow-snapshot report-builder | Expensify, Google Drive, Gusto, Intuit QuickBooks, MYOB, NetSuite, PayPal, Ramp, Shopify, Square, Stripe, Xero, Zoho Books |
/tax-prep | Makes sure your books are closed, then prepares your quarterly taxes or 1099 list for your accountant.Runs month-end-prep tax-season-organizer | Expensify, Gusto, Intuit QuickBooks, MYOB, NetSuite, Notion, PayPal, Ramp, Shopify, Square, Stripe, Xero, Zoho Books |
/plan-payroll | Checks you'll have the cash for payroll, drafts reminders for overdue invoices, and gets the run ready for you to submit.Runs cash-flow-snapshot invoice-chase payroll-prep | Airwallex, Gmail, Gusto, Intuit QuickBooks, Microsoft 365, MYOB, NetSuite, Notion, PayPal, Ramp, Shopify, Square, Stripe, Xero, Zoho Books |
inbox-manager | Sorts your inbox, tells you what needs you, and drafts replies in your voice. | Gmail, Google Calendar, Microsoft 365, Notion, Slack |
report-builder | Builds a report you describe in plain English and saves it so you can rerun it anytime. | Any data source |
ap-processor | Pulls bills from your inbox or uploads, codes them to the right account, and lines up who to pay. | Expensify, Gmail, Intuit QuickBooks, NetSuite, Notion, Ramp, Xero, Zoho Books |
payroll-prep | Checks timesheets, flags anything that looks off, and gets payroll ready for you to submit. | Gusto, Intuit QuickBooks, MYOB, NetSuite, Notion, Xero, Zoho Books |
inventory-planner | Tracks how fast each item sells, warns you before you run out, and drafts the reorders. | Google Calendar, Intuit QuickBooks, NetSuite, Shopify, Square |
ticket-deflector | Reads a customer email, looks up their order and history, and drafts a reply matched to the situation. | Atlassian, Gmail, HubSpot, Notion, PayPal, RingEX Chat, Shopify, Square, Stripe, Zoho Desk |
cash-flow-snapshot | Reads cash, invoices, bills, and incoming settlements and builds a 30/60/90-day forecast with the tight weeks flagged. | Gusto, Intuit QuickBooks, MYOB, NetSuite, PayPal, Ramp, Shopify, Square, Stripe, Xero, Zoho Books |
invoice-chase | Ranks overdue invoices and drafts a reminder for each one, matched to how that customer has paid before. | Airwallex, Gmail, Intuit QuickBooks, Microsoft 365, MYOB, NetSuite, Notion, PayPal, Shopify, Square, Stripe, Xero, Zoho Books |
month-end-prep | Reconciles your books against your payment processors, flags what's off, and writes the close packet for your accountant. | Expensify, Gusto, Intuit QuickBooks, MYOB, NetSuite, PayPal, Ramp, Shopify, Square, Stripe, Xero, Zoho Books |
tax-season-organizer | Calculates quarterly estimated taxes or builds a year-end 1099 list, formatted for your accountant. | Expensify, Gusto, Intuit QuickBooks, MYOB, NetSuite, Notion, PayPal, Ramp, Square, Stripe, Xero, Zoho Books |
business-pulse | One page: cash, sales trend, pipeline, this week's calendar, and the one thing that most needs you. | All connectors |
hiring-screener | Ranks your applicants against the job's requirements, drafts replies, and schedules interviews. | Docusign, Gmail, Google Calendar, Google Drive, Gusto, Microsoft 365, Trello |
contract-review | Reads a contract and writes a plain-English summary, a red-flag list, and a marked-up redline. | None required; optional Docusign, Gmail |
job-post-builder | Writes a job post, a structured interview guide with a scoring rubric, and an offer letter template. | None required; optional Docusign, Gmail, Google Drive |
| Grow the business | ||
/call-list | Picks the top leads to call today and writes a call card with talking points for each.Runs lead-triage | Apollo, Clay, Gmail, Google Calendar, HubSpot |
/grow-pipeline | Finds new prospects, writes outreach in your voice, and logs every touch in your CRM.Runs lead-finder outreach-composer crm-autopilot | Apollo, Clay, Gmail, HubSpot; Google Calendar, Intuit Mailchimp, Intuit QuickBooks, Microsoft 365, Monday.com, Notion, PayPal, RingEX Chat, Salesforce, Shopify, Stripe, Trello, Zoho CRM, Zoom |
/speed-to-lead | Answers new inquiries on nights and weekends and updates your CRM.Runs speed-to-lead outreach-composer crm-autopilot | Gmail, Google Calendar, HubSpot; Apollo, Clay, Intuit Mailchimp, Microsoft 365, Monday.com, Notion, RingEX Chat, Salesforce, Slack, Trello, Zoho CRM, Zoom |
/marketing-monday | One page to start the week on growth: what's working, what customers are saying, and what competitors changed.Runs growth-pulse review-reputation | Apollo, Clay, Gmail, HubSpot, Intuit Mailchimp, Intuit QuickBooks, Monday.com, PayPal, Shopify, Slack, Square, Stripe, TikTok Ads, Zoho CRM, Zoho Desk |
/reactivate | Finds customers who've stopped buying and drafts personal win-back messages for each one.Runs review-reputation outreach-composer crm-autopilot | Apollo, Clay, Gmail, Google Calendar, HubSpot, Intuit Mailchimp, Intuit QuickBooks, Microsoft 365, Monday.com, MYOB, NetSuite, Notion, PayPal, RingEX Chat, Salesforce, Shopify, Square, Stripe, Trello, Xero, Zoho Books, Zoho CRM, Zoho Desk, Zoom |
lead-finder | Finds new prospects that look like your best customers, with the right person to contact at each. | Apollo, Clay, HubSpot, Intuit QuickBooks, Notion, PayPal, Shopify, Stripe |
lead-triage | Scores your leads on engagement, fit, and urgency, and writes a call card for the top ones with talking points. | Apollo, Clay, Gmail, Google Calendar, HubSpot |
outreach-composer | Writes outreach and follow-up emails that sound like you, personalized to each prospect. | Apollo or Clay, Gmail or Microsoft 365, HubSpot, Intuit Mailchimp |
speed-to-lead | Answers new inquiries fast with a reply and real meeting times, and flags hot leads for you. | Gmail, Google Calendar, HubSpot, Notion, RingEX Chat, Slack |
proposal-builder | Turns your notes, photos, or an RFP into a priced proposal and sends it for signature once you approve. | Apollo, Atlassian, Canva, Docusign, Gmail, Google Drive, Intuit QuickBooks, Microsoft 365, MYOB, NetSuite, Notion, PayPal, Square, Stripe, Trello, Xero, Zoho Books, Zoom |
ad-manager | Shows what your ads are earning and wasting, suggests changes, and makes them once you say yes. | Canva, HubSpot, Intuit QuickBooks, Shopify, Square, TikTok Ads; other ad platforms via build-connector |
seo-ai-visibility | Checks how easily customers can find you on search engines and AI assistants, and gives you the fixes. | None required; optional Shopify, Wix |
growth-pulse | One page on growth: sales by channel, marketing results, customer reviews, and three actions for this week. | Gmail, HubSpot, Intuit Mailchimp, Intuit QuickBooks, PayPal, Shopify, Slack, Square, Stripe, TikTok Ads |
canva-creator | Builds the campaign from an approved brief: posting calendar, social designs, captions, and email copy. | Canva, HubSpot, Shopify, Square |
social-content-engine | Keeps your social calendar full with on-brand posts in your voice, ready for your approval. | Canva, HubSpot, Intuit Mailchimp, Notion, Shopify, Trello |
review-reputation | Gathers your reviews and customer feedback into themes, drafts review replies, and spots customers who've gone quiet. | Gmail, HubSpot, Monday.com, PayPal, Shopify, Square, Stripe, Zoho CRM, Zoho Desk |
crm-autopilot | Keeps your CRM up to date from your emails, calls, and meetings, and flags deals that have gone quiet. | Emergent, Gmail, Google Calendar, HubSpot, Monday.com, Notion, RingEX Chat, Salesforce, Trello, Zoho CRM, Zoom |
content-strategy | Reads your sales data, finds what's selling and what isn't, and drafts a content plan that pushes the winners. | Intuit QuickBooks, Notion, PayPal, Shopify, Square, Stripe |
grant-rfp-writer | Finds grants and bids you qualify for, tells you which are worth pursuing, and drafts the application. | Docusign, Google Calendar, Google Drive or Microsoft 365, Trello |
The tools listed are the defaults. When you customize the plugin, you can point a skill at the tools you actually use — a different payment processor, accounting tool, or CRM — and the skill reads from those instead.
Customize the plugin for your business
The skills come with defaults written for a typical small business. There are two ways to make them yours.
Ask Claude to customize the plugin for your business. Start a new conversation and type this prompt in the chat bar:
Customize the "small-business" plugin for me based on my company.
Claude asks about your business — what you do, who works with you, what's hardest right now — and rewrites the plugin's defaults to match. Claude shows the result as a file card. Select Save plugin to add it to your account. From then on, the skills carry your context: your industry, your team size, your priorities, the way you like things done.
As you do tasks with Claude that run these skills and see the output they produce, you can tell Claude to update any of them at any time. Say what you'd like different, and save the plugin again when Claude shows the updated version. Over time the skills get more tailored to how you like things done and how you want the outputs to come out.
For the full pattern, see How to customize plugins in Claude(opens in new tab).
Examples to try
Pick something that's on your list this week and describe it the way you'd describe it to someone you trust to handle it. Claude reads your prompt and runs the skill that fits.
Set up the plugin
- Get me started. I run a coffee roaster with two cafes, a wholesale business, and an online shop.
Extend beyond what's available
- My roasting software isn't on your list. Can you connect to it so I can see each day's roast batches?
- Every Monday I pull last week's wholesale orders and email cafes about anything we're short on. Can you turn that into something I can just ask for?
Run the business
- Pay the bills. Can I cover everything due this week and still make payroll?
- We're running low on beans and bags. Figure out what to reorder and draft the POs for my suppliers.
- Run my weekly numbers pack and send it to me every Monday morning.
- Give me my Monday brief. What do I need to know this week?
- Close the books for August and get the packet ready for my accountant.
- Get me ready for taxes. Close out the quarter and tell me what to set aside for my estimated payment.
- Money's tight and payroll is due Friday. Can I make it, and if so, get the run ready?
Grow the business
- Who should I call today? Give me my top 5 with talking points.
- Fill my funnel. Find cafes like my best wholesale accounts and write the outreach.
- Run speed-to-lead every night and weekend so no inquiry sits unanswered.
- Give me my Monday marketing brief. What's working, what are customers saying, and what did competitors change?
- Some of our regulars haven't ordered in months. Find who's gone quiet and help me win them back.
For a step-by-step walkthrough of three of these — payroll, the month-end close, and the Monday brief — see Using Claude for your small business(opens in new tab).
Practice: run one skill yourself
Take one job from your week, one where you already know roughly what the answer should look like, and describe it in the chat bar the way you'd hand it to a person:
Which invoices are overdue, and which ones should I follow up on first?
Swap in your own job if invoices aren't the one on your mind this week, keeping the wording plain, with no skill name. Claude picks the skill that fits. If what comes back isn't the job you meant, type / and choose the skill yourself.
Before you approve anything, check the result against something you already know:
- Confirm one line against your books. Pick a customer you know offhand and check that what the draft reminder says about them matches your records.
- Scan the list for anything that doesn't belong. An invoice you know was settled showing up as open is your cue to stop and sort out the mismatch before anything goes out.
The habit to keep: describe the job, let Claude pick the skill, and check the result against something you know before you approve it. It works the same for every skill in this plugin.
Things to note
- You approve before anything sends, posts, or pays — skills draft, propose, and stage. Nothing goes out until you say so.
- Your existing permissions hold — Claude reads what your account in each tool can read. It can't see data you don't already have access to.
- Anthropic doesn't train Claude on your business data — and the permissions you've already set in your tools still apply. If an employee can't see something in QuickBooks today, they can't see it through Claude. The full policy is in the Trust Center(opens in new tab).
- The big decisions stay with you — Claude prepares the work and shows you what it found, but the calls that matter — what to charge, what to sign, what to send your accountant — are yours and your professionals' to make.
- Some features depend on your plan in a connected tool — generating designs or staging sends may need a higher tier in that tool. When something isn't available, the skill tells you and offers a workaround.
Learn more
- Introducing Claude for Small Business(opens in new tab) — the launch announcement
- Using Claude for your small business(opens in new tab) — workflows the plugin runs end to end
- How to customize plugins in Claude(opens in new tab) — make the skills run from your context
- What are skills(opens in new tab) — how skills work in Claude