Loading

How to use Claude in Excel for accounting: Revenue model validation

Use Claude to validate ASC 606 revenue models, surface reconciliation issues, and build financial visualizations

10 minClaude for Excel
Loading

Claude in Excel works directly inside your spreadsheet through a sidebar, reading your data and making changes through conversation. In this tutorial, you'll see how an accountant uses Claude to validate an ASC 606 revenue recognition model—the kind of multi-tab workbook you might inherit during an audit or acquire in a transaction.

What you'll learn

Understand workbooks you didn't build — Ask Claude to explain how tabs connect. It reads every sheet first, then maps the structure—how schedules tie together, where data flows, what feeds into what.

Surface errors and inconsistencies — Claude catches reconciliation gaps, duplicate entries, and missing data across multiple sheets. Instead of clicking through tabs yourself, you see everything it found upfront—and choose what to tackle first.

Fix issues with confirmation — When Claude finds a problem, it shows you what's wrong, explains the recommended fix, and waits for your go-ahead. You stay in control of what changes.

Add columns and formatting through conversation — Describe what you need—status indicators, legends, new calculations—and Claude builds it. It learns patterns from your existing data and applies them consistently.

Create charts by describing them — Tell Claude what visualization you need. It creates helper tables when necessary, builds the chart, and will rebuild if the first version isn't right.

In this video

Follow along with the video, or copy these prompts to try in your own workbook.

0:00 — Get oriented in an unfamiliar model

Ask Claude to explain a workbook you've inherited or need to audit. Claude reads every tab before responding, giving it full context for follow-up questions.

Walk me through this model. What's on each tab and how does everything tie together?

1:13 — Let Claude surface issues for you

After reading the workbook, Claude proactively identifies problems: reconciliation gaps, duplicate entries, missing data. You choose which to tackle first.

Yes, please look at the reconciliation issue first.

2:17 — Fix data with confirmation

Claude shows you what it found and what it recommends. It won't make changes until you say so.

Yes, go ahead.

3:09 — Add columns through conversation

Describe what you want—status indicators, legends, new calculations—and Claude adds them.

Add a check mark column showing testing status for each contract. Use ✓ for tested, IP for in progress, and NP for not yet started. Add a legend at the bottom.

4:24 — Create charts by describing them

Tell Claude what visualization you need. It creates helper tables when necessary and will rebuild if the first version isn't right.

Create a waterfall chart showing the Q3 deferred revenue rollforward—beginning balance, bookings, revenue recognized, adjustments, and ending balance.

6:11 — Return to earlier issues

Claude remembers everything from your conversation. Circle back to issues it flagged earlier without re-explaining.

Let's go back to the issues you identified—a missing journal entry and one other I think?

What to notice

Claude reads before it answers. When you ask about the model, Claude doesn't guess—it reads all six sheets first, then explains how they connect. This prevents errors from incomplete context and gives Claude the baseline it needs for follow-up questions.

Issues surface together. Instead of discovering problems one at a time as you click through tabs, Claude presents everything it found upfront: the reconciliation gap, the duplicate, the missing entry, the flagged items. You decide what to tackle first.

Changes require confirmation. Claude shows the math, explains what will change, and waits for your "yes, go ahead" before modifying anything. You see exactly what's happening and can verify the logic.

Context carries through the conversation. When you say "let's go back to the issues you identified," Claude remembers what it flagged earlier. You don't need to re-explain or re-read the model.

Claude learns patterns from your data. When adding September journal entries, Claude analyzed the existing July and August entries, identified that revenue splits 80% Platform / 12% Support / 8% Services, and applied that same logic. The new entries follow your established pattern.

Next steps

This tutorial shows one use case: validating an ASC 606 revenue model with reconciliation issues and missing entries. The same approach works for any multi-sheet model where you need to understand the structure, catch problems, or extend what's already built—budgets, forecasts, audit workpapers.

Get started:

  • Install Claude in Excel from Microsoft AppSource
  • Open it with Ctrl+Option+C (Mac) or Ctrl+Alt+C (Windows)
  • Start with "Walk me through this model" on any spreadsheet you've inherited

Learn more: