Claude for Excel(opens in new tab) brings Claude directly into your spreadsheet workflow. It appears as a sidebar that can read your entire workbook—every tab, every formula, every relationship between cells—and help you understand, fix, and extend what's there.
This tutorial walks through an HR headcount planning model: four tabs, formulas linking everywhere, and errors that need fixing. You'll see how to use plain language to get Claude to map a workbook you've inherited, trace and fix formula errors, run what-if scenarios, and build new calculations that reference data across sheets.
What you can do
Understand workbooks you didn't build
Ask Claude to explain how tabs connect. It reads everything first, then maps the data flow—which cells feed into which sheets, where assumptions live, how totals roll up.
Find and fix formula errors
Claude catches broken references and traces where they cascade. Instead of hunting through tabs, you see every affected cell at once—and choose how to fix it.
Run scenarios instantly
Change an assumption and see the impact across departments, totals, and downstream calculations. Claude recalculates and summarizes what shifted.
Build formulas with business logic
Describe what you want calculated. Claude writes formulas that reference the right cells, apply conditional logic based on job levels or departments, and stay connected to your assumptions—not static values you'd have to update manually.
Create visualizations from plain language
Ask for a pivot table or chart. Claude builds it from your data and tells you what stands out.
In this video
Follow along with the video, or copy these prompts to try in your own workbook.
0:51 — Get oriented in an inherited model
The spreadsheet has four tabs—Assumptions, Headcount, Compensation, Summary—with formulas linking everywhere. Ask Claude to explain how it all connects before you start making changes.
Walk me through this workbook—what's on each tab and how do they connect?
1:18 — Claude maps data flow and finds errors
Claude reads all four sheets, then returns a visual diagram showing how data flows from Assumptions through to Summary. It also catches #REF! errors you didn't ask about—and maps every cell they affect across three sheets.
1:57 — Investigate a broken formula
A #REF! error is cascading through the model. Claude traces it to a deleted cell reference, analyzes the pattern in nearby cells, and figures out what the value should be.
There's a #REF! error in cell E15 on the Headcount tab. What's causing it and can you fix it?
2:33 — Choose how to fix it
Claude doesn't just fix the error—it explains the root cause, shows you the options (0, 1, or a custom value), and lets you decide. You stay in control of what changes.
3:18 — Run a what-if scenario
Change one assumption and see the impact everywhere. Claude updates the model, then returns a before/after comparison by department so you can see which teams are hit hardest.
Update the plan to assume 15% attrition instead of 10%. Show me what changes across departments.
4:26 — Create a pivot table and chart
Describe the visualization you need. Claude builds a pivot table from your headcount data, adds a stacked bar chart, and surfaces insights—like which job level has the most people and where they're concentrated.
Create a pivot table showing headcount by department and level, then add a stacked bar chart to visualize it.
5:33 — Build a calculated column with business logic
Ask for a new column and Claude writes actual formulas—not static values. Here, it pulls benefit rates from the Assumptions tab and applies different bonus percentages based on job level (10% for ICs, 15% for managers, 20% for directors).
Add a column that calculates the fully-loaded cost per employee using the rates on the Assumptions tab.
What to notice
Claude reads before it answers.
When you ask about the workbook, Claude doesn't guess—it reads all four sheets first, then explains how they connect. This prevents errors from incomplete context.
Errors surface with their full impact.
A single broken reference can cascade across multiple sheets. Claude shows you every affected cell so you understand the scope before you fix anything.
Claude values your input
For deeper understanding, ask Claude to explain its reasoning before making changes. You can always request that Claude walk through its thinking, and if something doesn't look right, undo (Cmd+Z or Ctrl+Z) reverses most actions.
Formulas stay formulas.
When Claude builds a new calculated column, it writes actual Excel formulas that reference your Assumptions tab and apply conditional logic. If your assumptions change later, the calculations update automatically.
Get started
- Install Claude for Excel from the Claude for Microsoft 365 listing on Microsoft AppSource(opens in new tab)
- Open it with Ctrl+Option+C (Mac) or Ctrl+Alt+C (Windows)
- Start with "Walk me through this workbook" on any spreadsheet you've inherited
Claude for Excel is available on all paid plans.
Learn more: