What is the Clinical Trial Protocol Draft Generation demo skill?
The Clinical Trial Protocol Draft Generation demo skill digests initial documentation about a new medical device or investigational drug, and follows regulatory guidelines to generate an initial phase 2 or 3 trial protocol draft. It does this by:
- Searching for relevant FDA guidances to determine classification & pathway
- Reviews OpenFDA and ClinicalTrials.gov for predicate devices and similar trials
- Uses a statistically significant sample size calculator to the determine treatment arm
- Drafts an initial full protocol following the formal FDA/NIH template for IND & IDE protocols
This is a sample skill that gives you a starting point to customize for your own use cases. Be sure to review the README.md(opens in new tab) file before using the skill.
Who should use the Clinical Trial Protocol Draft Generation demo skill?
This skill is designed for regulatory affairs professionals at pharmaceutical and medical device companies who need to draft clinical trial protocols and determine their regulatory pathway without writing code from scratch.
How to access the skill in Claude.ai(opens in new tab)
For Organization Owners (Team and Enterprise)
- Download the ZIP file for
clinical-trial-protocol-skill(opens in new tab) - Review the sample skill thoroughly and make edits and adjustments to fit your organization’s workflows
- Open Organization settings(opens in new tab), search for “Skills” and click the first result. Make sure the switches for skills and code execution are both turned on.
- Open your organization’s skills and plugins(opens in new tab), select the add button at the top, and upload the skill zip file
Learn about provisioning and managing skills for your organization(opens in new tab)
For Individual Claude Users
- Download the ZIP file for
clinical-trial-protocol-skill(opens in new tab) - Review the sample skill thoroughly and make edits and adjustments to fit your workflow
- Open skills in Claude(opens in new tab) and select Add. If you don’t see skills or Add, search Settings for “Code execution” and make sure it’s on (on a Team or Enterprise plan, contact your team admin).
- Choose the upload option, then select the skill zip file
How to access the skill in Claude Code
Command
/plugin marketplace add anthropics/life-sciences/plugin install clinical-trial-protocol@life-sciences