What is the Instrument Data to Allotrope skill?
The instrument-to-allotrope skill converts raw laboratory instrument output files (CSVs, Excel, Txt, etc.) into standardized Allotrope(opens in new tab) Simple Model (ASM) JSON format or flattened 2D CSVs for easier integration with LIMS, ELNs, and data lakes. It auto-detects instrument types and when applicable, uses the allotropy library(opens in new tab) (authored by Benchling) to parse files. It also generates exportable Python parser code so data engineers can reliably replicate the conversion in production pipelines. Users may consider customizing the skill to use their specific data schemas or file output formats instead of the Allotrope standard.
Who should use the Instrument Data to Allotrope skill?
This skill is designed for lab scientists, data managers, and informatics teams working with laboratory instruments who need to standardize disparate instrument outputs (cell counters, plate readers, spectrophotometers, etc.) into a consistent format for downstream analysis, regulatory submissions, or integration with enterprise data systems without writing code from scratch.
How to access the skill in Claude.ai(opens in new tab)
For Organization Owners (Team and Enterprise)
- Download the ZIP for the instrument-data-to-allotrope skill here(opens in new tab)
- Open Organization settings(opens in new tab), search for “Skills” and click the first result. Make sure the switches for skills and code execution are both turned on.
- Open your organization’s skills and plugins(opens in new tab), select the add button at the top, and upload the skill zip file
Learn about provisioning and managing skills for your organization(opens in new tab)
For Individual Claude Users
- Download the ZIP file for the instrument-data-to-allotrope skill here(opens in new tab)
- Open skills in Claude(opens in new tab) and select Add. If you don’t see skills or Add, search Settings for “Code execution” and make sure it’s on (on a Team or Enterprise plan, contact your team admin).
- Choose the upload option, then select the skill zip file
How to access the skills in Claude Code
- Download the ZIP file for the instrument-data-to-allotrope skill(opens in new tab)
- On your own computer, unzip it into a new folder named
instrument-data-to-allotropeinside~/.claude/skills/, so that the skill'sSKILL.mdfile is at~/.claude/skills/instrument-data-to-allotrope/SKILL.md - Start Claude Code and run
/skillsto check that instrument-data-to-allotrope is listed
Learn about where Claude Code loads skills from(opens in new tab).