Loading

How to use the Prior Auth Review sample skill with Claude

How to use the Prior Auth Review sample skill with Claude

3 minClaude

What is the Prior Auth Review sample skill?

The Prior Authorization skill is a sample skill that digests request packet documentation and performs several initial checks to be verified by a human reviewer. These include:

  • NPI Physician Registry
  • ICD-10 Lookup
  • CMS Coverage Database
  • CPT Codes

It then extracts clinical data to summarize the argument for medical necessity and confirms all the required documentation is present.

This is a sample skill that gives you a starting point to customize for your own use cases. Be sure to review the README.md file before using the skill.

Who should use the Prior Auth Review sample skill?

This skill is designed for payer clinical reviewers who need to significantly reduce the time to initial recommendation without writing code from scratch.

How to access the skill in Claude.ai

For Organization Owners (Team and Enterprise)

  1. Download the ZIP file for prior-auth-review-skill
  2. Review the sample skill thoroughly and make edits and adjustments to fit your organization’s workflows
  3. Open Organization settings, search for “Skills” and click the first result. Make sure the switches for skills and code execution are both turned on.
  4. Open your organization’s skills and plugins, select the add button at the top, and upload the skill zip file

Learn about provisioning and managing skills for your organization

For Individual Claude Users

  1. Download the ZIP file for prior-auth-review-skill
  2. Review the sample skill thoroughly and make edits and adjustments to fit your workflow
  3. Open skills in Claude and select Add. If you don’t see skills or Add, search Settings for “Code execution” and make sure it’s on (on a Team or Enterprise plan, contact your team admin).
  4. Choose the upload option, then select the skill zip file

How to access the skill in Claude Code

Command

/plugin marketplace add anthropics/healthcare
/plugin install prior-auth-review@healthcare