Loading

How to use the Scientific Problem Selection Skill with Claude

How to use the Scientific Problem Selection Skill with Claude

3 minClaude

What is the Scientific Problem Selection skill?

A systematic workflow based on Fischbach et al., 2024 that guides scientists from initial ideation through project execution, helping them choose high-impact problems by generating ideas through structured "intuition pumps," rigorously assessing risk via assumption analysis, selecting appropriate success metrics, strategically fixing parameters, and navigating decision trees when projects inevitably encounter adversity.

Who should use the Scientific Problem Selection skill?

This skill is designed for scientists and engineers at any career stage and in any domain of research who are looking to carefully deliberate on the selection and refinement of a scientific problem. The skill is designed to collaborate with scientists as they identify new problems, assess the likelihood of success versus potential impact of research directions, and strategically pivot when projects hit roadblocks—without relying solely on intuition or ad hoc mentorship. The skill can be used as an end-to-end collaborator or for any single step of the process.

How to access the skill in Claude.ai

For Organization Owners (Team and Enterprise)

  1. Download the ZIP for the scientific-problem-selection skill here
  2. Open Organization settings, search for “Skills” and click the first result. Make sure the switches for skills and code execution are both turned on.
  3. Open your organization’s skills and plugins, select the add button at the top, and upload the skill zip file

Learn about provisioning and managing skills for your organization

For Individual Claude Users

  1. Download the ZIP file for the scientific-problem-selection skill here
  2. Open skills in Claude and select Add. If you don’t see skills or Add, search Settings for “Code execution” and make sure it’s on (on a Team or Enterprise plan, contact your team admin).
  3. Choose the upload option, then select the skill zip file

How to access the skills in Claude Code

Command

/plugin marketplace add anthropics/life-sciences
/plugin install scientific-problem-selection@life-sciences