Loading

How to use the scVI-Tools bioinformatics skill bundle with Claude

How to use the scVI-Tools bioinformatics skill bundle with Claude

3 minClaude

What is the scVI-Tools skill bundle?

A single skill that provides comprehensive access to deep learning-based single-cell analysis using scvi-tools and the scVerse ecosystem, covering batch integration (scVI, scArches), cell type annotation (SCANVI, CellAssign), spatial transcriptomics deconvolution (DestVI, Tangram, cell2location, Stereoscope), chromatin accessibility analysis (PeakVI, scBasset), multimodal data integration (TotalVI for CITE-seq, MultiVI for RNA+ATAC), and perturbation analysis (contrastiveVI). Each skill provides step-by-step workflows, parameter tuning guidance, and troubleshooting for its respective scvi-tools model.

Who should use the scVI-Tools skill bundle?

This skill is designed for scientists analyzing single-cell, including spatial, epigenetic and scRNA, data who want to leverage deep learning methods from scvi-tools without needing to read through extensive documentation—particularly useful for researchers working with multi-batch experiments, multimodal assays (CITE-seq, multiome), spatial transcriptomics, or scATAC-seq who need guidance on model selection, parameter tuning, and best practices.

How to access the skills in Claude Code

  1. Download the ZIP file for the scvi-tools skill
  2. On your own computer, unzip it into a new folder named scvi-tools inside ~/.claude/skills/, so that the skill's SKILL.md file is at ~/.claude/skills/scvi-tools/SKILL.md
  3. Start Claude Code and run /skills to check that scvi-tools is listed

Learn about where Claude Code loads skills from.

How to access the skill in Claude.ai

For Organization Owners (Team and Enterprise)

  1. Download the ZIP for the scvi-tools skill here
  2. Open Organization settings, search for “Skills” and click the first result. Make sure the switches for skills and code execution are both turned on.
  3. Open your organization’s skills and plugins, select the add button at the top, and upload the skill zip file

Learn about provisioning and managing skills for your organization

For Individual Claude Users

  1. Download the ZIP file for the scvi-tools skill here
  2. Open skills in Claude and select Add. If you don’t see skills or Add, search Settings for “Code execution” and make sure it’s on (on a Team or Enterprise plan, contact your team admin).
  3. Choose the upload option, then select the skill zip file