Loading

How to use the single-cell-rna-qc skill with Claude

Learn how to use the single-cell-rna-qc skill to perform quality control analysis on single-cell RNA-seq data with MAD-based filtering and visualization capabilities.

3 minClaude

What is the single-cell-rna-qc skill?

The single-cell-rna-qc skill gives Claude the ability to perform quality control on single-cell RNA-seq data using scverse best practices with MAD-based filtering and comprehensive visualizations for .h5ad and .h5 files.

Who should use the single-cell-rna-qc skill?

This skill is designed for bioinformaticians, computational biologists, single-cell genomics researchers, and data scientists working with single-cell RNA-seq data who need to quickly assess data quality, identify and filter low-quality cells, and generate standard QC visualizations without writing code from scratch.

How to access the skill in Claude Code

  1. Download the ZIP file for the single-cell-rna-qc skill
  2. On your own computer, unzip it into a new folder named single-cell-rna-qc inside ~/.claude/skills/, so that the skill's SKILL.md file is at ~/.claude/skills/single-cell-rna-qc/SKILL.md
  3. Start Claude Code and run /skills to check that single-cell-rna-qc is listed

Learn about where Claude Code loads skills from.

How to access the skill in Claude.ai

For Organization Owners (Team and Enterprise)

  1. Download the ZIP for the single-cell-rna-qc skill here
  2. Open Organization settings, search for “Skills” and click the first result. Make sure the switches for skills and code execution are both turned on.
  3. Open your organization’s skills and plugins, select the add button at the top, and upload the skill zip file

Learn about turning on skills for your team

For Individual Claude Users

  1. Download the ZIP file for the single-cell-rna-qc skill here
  2. Open skills in Claude and select Add. If you don’t see skills or Add, search Settings for “Code execution” and make sure it’s on (on a Team or Enterprise plan, contact your team admin).
  3. Choose the upload option, then select the skill zip file