Some things land faster drawn than said, and a good teacher knows when to reach for the whiteboard.
Now, Claude can do that too. When a visual is the clearer answer to what you asked, Claude builds one as part of its response. The visual sits alongside the text, shaped directly to your ask — a diagram you click into as Claude explains, a chart you filter while you ask follow-ups, something that plays when the concept is a sound.
The visual streams in alongside the text and the conversation keeps going. You can adjust it, click into what's still unclear, or ask a follow-up and Claude draws the next one. If something turns out worth keeping, you can copy or download it for later.
You don't need to do anything special. Claude decides when a visual would help. You can also ask to explicitly trigger it — any version of "draw this," "show me," or "can I see that" works.
What this is, practically
- Appears as part of Claude's answer — in the flow of the conversation, not a side panel. If you've used Artifacts(opens in new tab), this is the lighter version.
- Interactive, often. Sliders, draggable points, buttons, interactive elements, and even sound.
- Built from what you gave it — can use context from the conversation, files you uploaded, or what Claude knows about you.
- Diagrams, charts, tools — not image generation.
- Web and desktop, all plans while in beta.
A few moments where this may help you
Here's what it looks like in practice — the prompt, the response, and the visual appearing mid-answer.
Seeing the explanation drawn out
A concept from lecture, a dense passage from a textbook, a thing you keep hearing about but can't picture— drawn so you can see what it actually means.
Interacting with the concept in chat
Some things you need to hear, or change, or click. Claude builds the interactive version so you're doing, not just reading.
Visualizing how things connect
Some concepts are spatial — things connect, one number feeds into another. Text forces you to hold it all in your head. Claude draws the connections so you can trace them.
Practicing what you just learned
Stay hands-on while you study — the quiz appears right where you're learning, so you're trying things while the idea is fresh.
Things to try out while studying with Claude
1. See the mechanism behind an explanation
When a concept has moving parts — a cycle, a cascade, a sequence that fires in order — a static diagram shows you one frame of it. Ask Claude, and you can turn the explanation into something more alive and interactive.
- "Show me how mechanism works, step by step — I want to watch it move, not just read the steps"
- "Walk me through one pass of this process. I want to see what happens at each stage"
- "A concept from class has moving parts I can't picture. Draw where each piece goes"
See it in action: Visualize the mechanism behind an explanation mid-chat →(opens in new tab)
2. See the thing you can't picture
Some passages describe a structure, a sequence, a shape and assume you can picture it. When you can't, paste the text. Claude draws the thing the words refer to. The explanation stays the same; what you get is the picture that was missing.
- "Here's a passage I can't picture. Draw what it's describing so I can see it."
- "I keep rereading this and it's not landing. Show me what this concept actually looks like."
- "The textbook explains this in words. I need the diagram it didn't include."
See it in action: Plan your course from its syllabus→(opens in new tab)
3. Apply a concept as you learn it
Sometimes the way to learn a thing is to practice it — try it, get it wrong, see why. Ask Claude for something interactive and you get a tool to practice on with the explanation right there as you go: a simulation where you change the inputs, a quiz that shows you where you're off, a problem that responds while you work it.
- "I get this concept on paper. Give me something interactive so I can try it and see what changes."
- "Explain this topic, then let me put it in my own words. Show me where I've got it wrong."
- "Quiz me on this concept — I want to find the gaps before the exam does."
See it in action: Apply a formula as you learn it →(opens in new tab)
4. Work through your own material
Bring what you have — lab data, lecture notes, a difficult problem. As you chat with Claude, a visual appears built around the topic: a chart to dig into together, a map of your notes, a quiz, a correction.
- "Here's my [data / notes / draft]. Help me see what's in it before I write anything up."
- "These are my notes so far. Map how the ideas connect so I can see what's still missing."
- "I know something's wrong in here: [upload]. Walk me through where I went off."
See it in action: Chart your data before you commit →(opens in new tab) · Map your lit review mid-conversation →(opens in new tab)
What you can do with what Claude draws
Make it interactive — If what you got is static and you want it to move, say so — "let me adjust this" or "make it interactive" is enough.
Go deeper — Buttons at the bottom of a visual send a follow-up. Click one and a new visual appears below. The first one stays, so you scroll between them. What you see in the first visual can shape the follow up questions for what you learn next.
Adjust — The first version is a starting point. Say what's missing, or what's too simple, or what's off and Claude redraws. Add a layer, make the practice harder, fix the formatting if it came back cramped. The visual can evolve with the conversation.
Evaluate — Look at what Claude drew with some skepticism. It's built for your question, not pulled from a verified source, so it can be wrong in ways a textbook figure usually isn't. Checking it is good for you: spotting an error means you understand well enough to notice one. Not being sure tells you where your grasp is still shaky. Both leave you better off than taking the picture at face value.
Save it. To keep your visual, hover over what Claude drew and a few options appear in the corner.
Copy as image— snapshot for notes or slides. The move most of the time.Download as SVGorDownload as HTMLfor the source code.
To reopen the interactive version later, or to share it, ask Claude to turn it into an artifact. The whiteboard becomes a document.
Take it further. Ask Claude to help you write up what clicked from the visual in a doc for your notes. Explain it to someone else to test whether it stuck. Or ask Claude to map what you now understand and what's still fuzzy; articulating one gap often surfaces the next. Either way, check the content against a real source before treating it as authoritative.
A few practical things
- If you expected a visual and didn't get one, any version of "show me" or "visualize this" brings one in.
- If the visual renders oddly — overlapping elements, cut-off labels — ask Claude to fix the formatting.
- Works on claude.ai(opens in new tab) web and the desktop apps. Not on mobile yet.
Go deeper — the full set of walkthroughs
Each of these is a complete use case with a tested prompt, a chat-window view of what Claude builds, follow-ups, and tips.
For students:
- Visualize the mechanism behind an explanation mid-chat(opens in new tab)
- Apply a formula as you learn it, in chat with Claude(opens in new tab)
For your own work and research:
- Chart your data in conversation with Claude before you commit to a reading(opens in new tab)
- Map your lit review mid-conversation to surface the underlying debate(opens in new tab)
- Work through grant options in chat with Claude(opens in new tab)
For teaching and planning:
- Bring your whiteboard lesson to life in conversation with Claude(opens in new tab)
- Plan your syllabus in chat with Claude — see which weeks are locked(opens in new tab)
Next time something isn't clicking, ask Claude to imagine it with you. Claude draws it, and the conversation continues from there.