Loading

Install financial services plugins for Claude

Add Anthropic's open-source financial services plugins to Claude for financial modeling, equity research, investment banking, private equity, and fund administration workflows.

3 minClaude Cowork

We offer a set of open-source plugins that extend Claude with specialized capabilities for financial services workflows, including financial modeling, equity research, investment banking, private equity, and fund administration.

These plugins are available in a public GitHub repository that you can add as a marketplace in Claude.

What's included

The repository contains a core plugin and several add-on plugins that build on it:

  • Financial analysis (core) — Build comparable company analyses, DCF models, LBO models, and 3-statement financials. This plugin also includes all shared MCP connectors for financial data providers. Add this first.
  • Investment banking — Draft CIMs, teasers, and process letters. Build buyer lists, run merger models, and create strip profiles.
  • Equity research — Write earnings updates and initiating coverage reports. Track catalysts and screen for new ideas.
  • Private equity — Source and screen deals, run due diligence checklists, draft IC memos, and monitor portfolio company KPIs.
  • Fund administration — Reconcile the general ledger, trace breaks, prepare accruals and roll-forwards, write variance commentary, and tie out NAV.
  • Operations — Parse KYC documents and check them against a rules grid.

The repository also includes partner-built plugins from LSEG and S&P Global, which bring their financial data and analytics directly into Claude.

Add the marketplace

  1. Open Claude.
  2. Go to Customize > Plugins > Add > Add marketplace.
  3. Select Browse Anthropic sources.
  4. Select Add next to Financial Services, then select Done.
  5. Once the marketplace is added, its plugins are available for you to add.

On a Team or Enterprise plan, you won't see Browse Anthropic sources. An admin adds Financial Services for the whole organization from Organization settings > Plugins & skills.

Add plugins

  1. On the Plugins page, find the financial services plugins.
  2. Select the financial analysis plugin, then Add. Add this one first, because it is the core plugin that provides shared tools and data connectors used by all other plugins.
  3. Add any additional plugins based on your workflow needs.
  4. If a plugin has connectors, connect them when asked.

Once added, plugins activate automatically. Skills are applied when relevant, or you can invoke them manually during your session by typing "/" or clicking the "+" button.

Available Skills

After you add them, you can use Skills like:

  • /comps [company] — Run a comparable company analysis
  • /dcf [company] — Build a DCF valuation model
  • /earnings [company] [quarter] — Generate a post-earnings update report
  • /one-pager [company] — Create a one-page company profile
  • /ic-memo [project name] — Draft an investment committee memo
  • /source [criteria] — Source deals based on criteria

MCP connectors

The financial analysis core plugin includes connectors for third-party financial data providers such as Daloopa, Morningstar, S&P Global, FactSet, Moody's, MT Newswires, Aiera, LSEG, PitchBook, Chronograph, and Egnyte.

Access to these connectors may require a separate subscription or API key from the respective provider. Contact your data provider for details.

Customize plugins for your firm

These plugins are designed as starting points. You can customize them to match your firm's workflows. Ask Claude to customize a plugin for your firm, or edit the plugin files in your own copy of the repository:

  • Add your firm's terminology, processes, and formatting standards to skill files.
  • Swap or add MCP connectors to point at your specific data providers.
  • Adjust workflow instructions to reflect how your team does analysis.
  • Use /ppt-template to teach Claude your firm's branded PowerPoint layouts.

When Claude makes the changes, it shows the result as a file card. Select Save plugin to add it to your account.

Good to know

  • Plugins are file-based. A skill can include executable scripts (Python, JavaScript, or Bash) in an optional scripts/ directory, and you can still customize a plugin without writing code or setting up infrastructure.
  • These plugins work across both Claude and Claude Code.
  • AI-generated financial analysis should always be reviewed by qualified professionals before being used in decision-making.

Learn more

See our blog post for more information: Cowork and plugins for finance.