Loading

How to make room for your best work with Claude Duet, a proactive agent

Learn about the work a proactive agent like Claude Duet makes possible, and set goals it can keep working toward while you’re away.

8 min

New to Claude Duet? Start with the intro, then come back here to hand off bigger goals.

Loading
Loading

1. Let Claude Duet automate your routine to-dos

Working with Claude usually begins when you have time to ask a question or start a task. But new work keeps coming in while you’re busy. A proactive agent like Claude Duet can help:

  • Before you start a task, to notice new work or updates and take the first step.
  • After you step away, to coordinate the work you’ve already started, on your own or with Claude, and keep it moving when you close the app.
Loading

Screens in this tutorial are simulated, with fictional data.

Describe the result you want, even if you’re not sure it’s possible. Once your apps are connected, Claude Duet might create a file, schedule a meeting, or reason through an idea with you, depending on what the work requires. It’s designed to ask for your approval before taking important steps, but it won’t always ask first.

Loading

2. Keep work moving while you’re away

Move from tasks to goals

A task is usually one step toward a larger goal. If you give Claude Duet one task at a time, you’re still left kicking off and coordinating the rest of the follow-up work. When you share the big-picture goal, Claude Duet knows what success looks like, so it can help plan the steps, spot problems early, or adjust as things change.

  • Share your intent: Describe the result you want and why it matters.
  • Keep the goal current: Tell Claude Duet when your objective or priorities change.
  • Check the work: Review the plan first, then compare the results with your goal.
  • Give feedback: Say what was good, what to change next time, and why. This helps Claude Duet better understand your goal.

When you start to delegate this way, a request can grow from one ask, to a routine, all the way to a long-standing goal:

  • A task: Write the webinar invite.
  • A routine: Send me the sign-up count each morning.
  • A goal: Help me get 200 webinar sign-ups by May 6. Draft a plan for the materials, promotion, and follow-up. Check the count each morning, and if it’s low, work out what to try next.
Loading

Manage your goals from one thread

A goal usually depends on work spread across several places. Claude Duet can notice a change in one place and take the next step in another, whether that’s across your connected apps, your Claude chats and projects, or websites and services in a browser. You can follow that work from one thread, even after you leave your desk. Connect the apps you work in, and review which projects and sessions Claude Duet can access.

Loading

When one topic starts to fill your main thread, start a channel for that topic. A channel is a separate thread with the same memory.

Loading

3. Tailor Claude Duet to how you work

Claude Duet can better help you reach your goals when it knows your preferences. It can see deadlines in your connected apps, but only you know what matters most and how you like to communicate.

Set your preferences

Because Claude Duet has memory, it can become more tailored to you as you give feedback and direction.

  • Ask for visuals: Request a timeline or chart when you want to understand something quickly.
  • Reinforce a format: When you like how a reply is organized, ask for that format from now on.
  • Share your priorities: Say what’s urgent and why, and what can wait.
Loading

Decide what Claude Duet can do without you

You don’t want to come back and find the work waiting on a simple yes. Set a standing rule by telling Claude Duet once which steps it can take on its own. It’s still designed to check in before taking high-risk actions. Start with what’s easy to undo, and add more rules as you review its work.

Loading
Loading

4. Take on work you couldn’t do before

Once Claude Duet is helping with the tasks you already do, look at your to-do list as a whole. What is the underlying goal? Sending a newsletter, following up on leads, and asking for referrals are all about finding new clients.

Other tasks could accomplish the same goal in a different way. However, you likely chose the tasks you had the time and skills to successfully complete. AI has different strengths, so you can ask for different kinds of work.

Your work is also limited to the things you notice or choose to begin. Even in a Claude chat, you have to know about a problem or opportunity before you can ask for help. Claude Duet can keep checking your connected apps and the web, so you can ask for work that starts when something changes over time.

Start from your true goal, and let Claude Duet figure out the best way to reach it using its strengths:

Loading

See how a to-do list can change:

Loading

Build your own prompt

Use what you learned to build one prompt, starting from the choices you made above. Send it once you’ve connected your apps and turned on notifications.

Loading