The Claude desktop app(opens in new tab) puts Claude on your computer. That lets Claude open from any app with a shortcut, work in more of your apps and websites, and directly read, edit, or save files in your folders to carry a task further from start to finish.
Working in code? See the Claude Code desktop docs(opens in new tab).
- 1. Claude is one shortcut awayYou want Claude without switching windows
- 2. Claude can work in your files, apps, and websitesThe work is in your files, an app on your computer, or a website
- 3. Claude can keep going while you're awayA task takes a while and needs your computer
- Get startedSet up Claude on a real piece of your work
Conversations, projects, memory, skills, uploads, voice, and your connectors (email, calendar, Slack, Drive) work the same on the web, your phone, and the desktop app.
1. Claude is one shortcut away
In the Claude desktop app(opens in new tab), quick entry is a small Claude window that opens on top of whatever app you're in. Reach it a few ways:
- Type: Double-tap Option on a Mac, or use the shortcut you set in Settings(opens in new tab) on Windows or Linux (beta), then type your question.
- Speak (Mac): Press Caps Lock, talk, then press it again (turn it on in Settings).
- Menu bar or system tray: Click the Claude icon in the menu bar (Mac) or system tray (Windows). Turn it on or off with the Menu bar or System tray setting in Settings(opens in new tab).
On a Mac you can also show your screen. Hover over a window to send a screenshot of it, or drag to capture part of the screen (the first time, choose Turn on screenshots). To attach a file, drag it onto the app icon or open it with Claude.
Voice, dictation, and uploads work on the web, your phone, and the desktop app (dictation isn't available on Linux yet); the desktop app lets you reach these features in Claude quickly, from whatever app you're in.
Things to ask with a screenshot:
- What do these numbers mean, and which one should I keep an eye on?
- Summarize what's on my screen right now.
- Help me word a reply to this message.
2. Claude can work in your files, apps, and websites
On the desktop app, Claude can work directly in the files, apps, and websites where your work already is. Instead of carrying material to Claude and results away, you let Claude handle the whole task in place. You can give Claude access to folders, apps, websites, or your screen.
Folders
On the web you might upload or drag in files. On the desktop app, Claude can go directly to your folders to read and edit what it needs and save finished work back to them.
To give access:
- From the message box, add a folder.
- Allow Claude to edit the files in it.
With that permission, Claude reads what it needs from the folder and saves finished work back to it.
Once Claude can see a folder, you can ask Claude to:
- Pull the numbers from a folder of PDF invoices into one spreadsheet.
- Sort a cluttered Downloads folder into clearly named subfolders.
- Each month, add the new invoices to that same spreadsheet, building a running record.
A task like that can later run on a schedule(opens in new tab).
Apps
Connectors(opens in new tab) are available wherever you use Claude and connect tools like your email, docs, and CRM. In addition to those, the desktop app lets you add extensions like Apple Notes or Messages on a Mac. Add them from Extensions in the desktop app(opens in new tab). See the extensions guide(opens in new tab).
Things to ask:
- Turn the action items from this thread into a new Apple note.
- Text Sam that I'm running ten minutes late.
- Pull my notes on the Rivera account into a summary I can send.
Websites
The built-in browser is a browser panel inside the desktop app, next to your task. Claude can open sites, read pages, click, type, and fill forms in it, and you watch each step as it happens. It has its own tabs and history, separate from your own browser, so your Chrome stays free for you while Claude works in its own window.
- In Settings, set the built-in browser as your preferred browser.
- Ask Claude to use a website.
- The first time Claude acts on that site, you choose to allow it once, allow it always for that site, or deny it. In Auto mode(opens in new tab), Claude acts on most sites without asking first.
Things to ask:
- Find the opening hours and phone number on this restaurant's site.
- Fill out this online form using the details in my folder.
- Check whether this part is in stock on the supplier's site.
A task in Claude, on the web or the desktop app, can also work in your own Chrome through the Claude in Chrome(opens in new tab) browser extension. The same extension opens Claude in Chrome next to the page you're on.
Your screen, through computer use (beta)
For work that isn't in your files, connected tools, or on the web, computer use lets Claude work in other apps and programs by using your screen, mouse, and keyboard. Claude usually tries a connector first, then the built-in browser, and turns to computer use when neither fits, because clicking through one step at a time is the slowest of the three.
Computer use suits installed software with no connector, like an accounting program, a design tool, or an internal company app, and work that moves between apps, such as taking figures from one program into another.
Once it's turned on in Settings, Claude uses computer use on its own when a task needs it, or when you ask for it directly. While it works, Claude is moving the cursor and typing.
Things to ask:
- Enter the receipts in this folder into my accounting app.
- Copy the figures from this spreadsheet into our internal ordering system.
- Resize these images in my photo editor and export them to this folder.
Record a skill
Skills(opens in new tab) are saved instructions that let Claude repeat a workflow the way you do it, whenever that work comes up. Some workflows are easier to show than to write down, so you can record one instead.
- Start it from the plus menu in the message box.
- Do the task once, saying what you're doing as you go.
- Choose Done, then review the skill Claude proposes and save it.
The skill is then available in Claude. While recording, don't type passwords or secrets, or show sensitive information or private conversations.
Things to record:
- Pull each store's weekly sales from its dashboard into our shared sheet.
- Copy new leads from the form into the CRM the way I do it.
- File each week's reports into the right folders by client.
All of it together
The desktop app lets a single task draw on your local files, your connectors(opens in new tab), and the web together. Uploading and connectors already work everywhere; here they combine with Claude's ability to view, edit, and save files directly on your computer.
Try prompts like:
- Read my resume in my Downloads folder and my project files in Google Drive, then look through job sites for roles that fit and shortlist the best ones.
- Compare the invoices in my Vendors folder against the bills in Gmail, then check each vendor's website for current pricing.
- Read the deck in my Pitch folder, check my calendar for the client meeting, and look up their latest news on their website.
3. Claude can keep going while you're away
Start a big task and step away. It keeps going after you close the window, and you can check on it or answer its questions from the web or the mobile app.
When the task is working in a folder, an app, or the browser on your computer, that computer is part of the task, so keep it on and awake with the desktop app open. Keep computer awake in Settings stops it from idle-sleeping while the app is open. The display can still turn off, and closing the laptop lid still puts it to sleep.
Get started
Download the desktop app(opens in new tab) for Mac, Windows, or Linux (beta).