Loading

One request, a workflow, or an agent

Test the simplest option first to choose whether your feature on Claude needs a single request, a workflow, or an agent.

10 minClaude Platform

Say your product gets support tickets, and you want Claude to write a reply to each one. Before you build anything, choose how much to build. A bigger build often gets better results, but it also tends to cost more and keep your customers waiting longer.

You can send a single request, run a workflow of several requests in an order your code sets, or use an agent that picks its own steps. Start with the simplest, and move to the next one only when a test shows the simpler one falls short.

Ask who decides the next step

The three options differ in who decides what happens after Claude answers.

  • With a single request, nothing happens next, and Claude's answer is the result.
  • In a workflow, your code decides. It sends the next request, in an order you wrote ahead of time.
  • With an agent, Claude decides. It chooses each next step and which tools to use.

To choose among the three options, first write down what a good result looks like. For the support tickets, a good reply might be one that answers the customer's question, follows your refund policy, and needs only light edits before it goes out. With that written down, you can test the simplest option against it and see whether it falls short.

Quick check

You plan a feature that drafts release notes from merged pull requests. You haven't built anything yet. What do you write down before you choose how much to build?

Start with a single request

A single request is one Messages API request, with one answer back. Along with the ticket, it can carry the help articles your code looks up for that ticket and a few past replies you liked, as examples to follow. For many features, a single request built this way is usually enough.

To see whether a single request is enough for your tickets, run it on real tickets from last month. Grade each reply against what you wrote down for a good one. Then read the replies that missed, and look at which kinds of tickets they answered. A test like this, with real inputs and a way to grade what comes back, is called an eval.

If the replies match what you wrote down, ship the single request and stop there. Where they miss, improve the request's instructions, articles, and examples before you move up.

One sign that a single request isn't enough is that a fix for one kind of ticket makes another kind worse. For example, you add your refund rules to the prompt, and the replies to technical questions get worse. When you keep trading one fix for another like this, try a workflow.

Quick check

A single request drafts release notes from merged pull requests. You run it on last month's releases and grade each note. What result tells you to try a workflow?

Move to a workflow when you can list the steps

Once a single request falls short, choose a workflow if you can write the steps down before the first ticket arrives. A workflow fits a task that splits cleanly into fixed steps.

A workflow for the support tickets could run in two steps:

  1. A first request sorts the ticket into one of three kinds: refund, technical question, or general question.
  2. Your code sends the ticket in a second request, with the prompt and help articles for that kind of ticket.

Each kind of ticket now has its own prompt, so a change to the refund prompt doesn't touch the technical replies.

Splitting a task into requests also lets you see what comes out between steps. Each step is its own request, so you can log it, grade it, and check it before the next one runs. For example, your code can check that the first request returned one of the three kinds, and send any other answer to a person.

This workflow makes your customers wait longer, because the second request can't start until the first one finishes. You accept that wait to get more accurate replies, and your test has to show that you get them.

A workflow no longer fits when you can't write the steps down ahead of time. For example, a reply needs Claude to look up the customer's order, and what it checks next depends on what it finds there.

Move to an agent only when you can't

Choose an agent only for an open-ended task, where Claude has to pick each next step with the tools you give it. Open-ended means it's hard or impossible to predict how many steps the task needs, and you can't write the steps down ahead of time.

For example, a customer writes that their parcel never arrived. Claude looks up their order history first and finds that the parcel went to an old address. So Claude reads your policy articles on wrong addresses next. Then it issues a refund or updates the ticket.

An agent costs more, and its mistakes can build on each other. The freedom to choose that makes an agent useful also makes it harder to test. It may run for many steps, so you need some trust in its decisions.

Before you choose an agent, answer these questions about the task:

  • Is a better result worth the higher cost and the longer wait?
  • Does Claude do this kind of task well?
  • Can a wrong step be caught and recovered from, with tests, a review, or a rollback?

If the answer to any of them is no, stay with a workflow or a single request. For the support tickets, that means you keep the workflow for the kinds of tickets whose steps you can list, and send the rest to a person.

An agent fits only the tickets where the order of lookups and refunds changes from ticket to ticket. A person approves each refund, so the answer to the third question is yes.

Quick check

Your release-notes workflow handles routine releases, but some need steps you can't list ahead of time. An agent would publish straight to customers, with no review and no way to pull a note back. What do you do for those releases?

Try it on a few feature ideas

Try each feature idea on the three options to see what happens to it.

Loading

Where to go next

Before you build any feature on Claude, write down what a good result looks like, start with a single request, and move up only when a test shows it falls short. Make the same choice now for the feature you're planning. To check your choice, name who decides the next step in your feature and the test result that would move you up.

The test that tells you when to move up is an eval. Next, take Introduction to evals to build a small eval on your own data.

Two more pages help once you've chosen. If your feature gives Claude tools, Tool use with the Messages API shows how to make tool use reliable, responsive, and cheaper to run. If you choose an agent, What are managed agents? covers a managed environment that runs the agent and its tools, so you don't build that part yourself.