Loading

How context affects Claude's performance and cost

Everything Claude knows about the world was either baked into the model during training, or is part of the current context. Learn where Claude's answers come from, where you might be using more tokens than expected, and how to be intentional about the tradeoff between cost and quality.

20 min

Many people use AI chat as an alternative to search. To do this safely, it's important to understand where LLMs get their information. When an LLM produces incorrect information, it's usually a side-effect of missing, incorrect, or low-quality context.

If you don't know why that happens, it's easy to feel that the model is attempting to deceive you by making up information. But once you understand where a model's knowledge comes from, you can more clearly anticipate where it might make a mistake. You can also see where your tokens are going, and decide when more context is worth paying for.

Where answers come from

It's a warm-up - just take a guess.

Quick check

When an AI chat model answers your question, where does the answer come from?

All three happen. The lesson goes through them in that order: knowledge from training, whatever you put into the conversation, and what the model looks up on its own.

Parametric memory

Models sometimes just... know things. That built-in knowledge is called parametric memory, because it's baked into the model's weights, or parameters.

Nobody set out to build an encyclopedia, but the facts that LLMs can recite from memory emerged as a side-effect of learning to predict text.

Where parametric memory runs out

Parametric memory is better at some things than others. Below are sentences a model is in the process of writing by predicting the most likely next word. Click to reveal the next couple of words in each sentence, and then decide for yourself whether or not the model produced correct information.

Loading

Adding context

Take a look at a question Claude can't answer from training alone.

In this widget, if we tweak our question by providing additional context, the task gets noticeably easier for the model.

Loading

The context window

A language model's context has a maximum size. At the time of writing, current flagship Claude models can hold up to a million tokens.

That's about three copies of Moby-Dick. So how does anyone ever run out of room?

In the early days of AI chat, hitting the limit meant starting over. You may have reached this limit yourself at some point with a chat interface in 2024 or 2025. And yet when it happens, you know you've written way less than a novel or three - most of us just aren't that chatty. So where did your million tokens go? Let's explore.

Filling the window

Drive a normal chat interaction and watch your context window fill. To keep this example digestible, we'll imagine a model with a much smaller context window of only 1,000 tokens.

Loading

Compaction

When the context window nears its limit, the app asks Claude to summarize the whole conversation so far, and then that summary replaces the context that was there before.

Compaction allows you to continue your conversation instead of starting a new one. Here's how it works:

  1. First, the app notices. Instead of sending a request that might overload the context window, the app withholds your next turn and initiates compaction.
  2. Next, Claude summarizes. The conversation so far is passed to Claude with a prompt like "attached is a conversation between a human and a model. Please produce a summary of everything that has happened so far."
  3. Finally, the conversation continues from that summary. The summary replaces the conversation history, and then your withheld query from step 1 is passed to Claude for a response.

Try it: compaction

Loading

Written memory

Memory is how a hard-limited window can feel infinite: Claude writes a note in one conversation, and the notes are added back in at the start of the next.

Think of memory as Claude writing things down, Memento style, and reading them back later: Claude wakes up fully refreshed after a nap and can look around at the memory files it previously wrote for itself. We'll call this written memory, so it doesn't get mixed up with parametric memory.

Compaction is how Claude can continue a single conversation beyond the context limit. Written memory is how Claude keeps important details in context across multiple conversations.

Read the sketch left to right. On Tuesday you state a preference and Claude visibly writes it down. Then, on Thursday, in a fresh conversation, Claude hasn't been told the preference again. But the memory note is quietly inserted into context before your first message. This process enables Claude to remember your preferences over time based on the direct feedback you share.

Loading

The memory makes it into future conversations, even in a brand new session without Tuesday's full context.

Different Claude products implement memory differently. Claude Code reads CLAUDE.md files throughout a codebase, whereas claude.ai keeps memory in its settings. But even if the location is different, the process is the same: Claude writes important information down, and then a later instance of Claude reads it back at the start of the next conversation.

A week of memory

Five days with the same assistant. Notice what it writes down, and compare that to what it looks up fresh.

Loading

Prepended context

Zooming out, a whole lot is added to the context before Claude sees your first token. The widget below shows what prepended context might be added to a conversation with Claude in a tool like Cowork. The exact contents vary from product to product.

Loading

Agentic context

Now that you know how important context is in augmenting Claude's capabilities, it's important to understand agentic context: when Claude decides to get more context before answering. You saw this happen in the earlier example about tomato plants, where Claude used a search tool rather than answering from parametric memory or the context it already had.

In the following widget, imagine you're Claude. The sidebar displays some info that was quietly inserted into context before the user's message. For each prompt, decide whether to answer from what you already know, or reach outside yourself for more context.

Loading

Claude makes this same decision on every turn, and how readily it reaches for more context depends partly on the effort setting. At higher effort, Claude is more likely to search, read, and check before answering, which usually means a better answer and a bigger context window. At lower effort, Claude is more likely to answer directly. Learn how to choose an effort level in Cowork and Chat or in Claude Code.

Tracing context

Take this example reply from Claude in Cowork. Each highlighted section was influenced by some of the prepended context. Click a section and identify where you think it came from.

Loading

What you can do now

  • You can name the difference between what's in the weights (parametric memory) and what's in the window (context).
  • You know the window has a ceiling, and that you're not the only author filling it.
  • You know that every turn re-sends the whole window, and you can be intentional about when to start a new session.
  • You understand that compaction is a summarization technique that can make the window feel infinite, but may drop details.
  • You can explain how written memory survives between sessions.
  • You can look at a Claude reply and make some guesses about how the prepended context may have shaped it.

Next: choose an effort level in Cowork and Chat · in Claude Code

Learn more: How AI works · AI capabilities and limitations