Loading

Prompting strategies for financial analysis

Learn how to write effective prompts for Claude's financial analysis capabilities focusing on clarity, specificity, and data management.

15 minClaude

Effective prompting helps you use Claude's financial analysis capabilities efficiently and accurately. This guide provides strategies for writing clear, specific prompts that produce the results you need while avoiding common issues that can lead to incomplete or overwhelming outputs.

Discovering What Data Claude Can Access

Before starting any financial analysis, it's essential to understand which data sources Claude has available. Different integrations provide different types of data—Daloopa focuses on SEC filings and fundamentals and Kensho offers comprehensive S&P Global market data and business relationships. Knowing what's accessible prevents wasted time requesting unavailable data.

Start your analysis sessions by confirming data availability:

  • "What S&P Global financial data can you access through Kensho?"

  • "Can you retrieve segment data through Daloopa?"

This preliminary step prevents requesting analyses that require unavailable data and helps you understand which integration to specify for different types of analysis.

Core Prompting Principles

Be Specific and Clear

Claude has access to vast amounts of financial data through multiple sources. Without specific instructions, you may receive more data than needed or miss critical metrics. Clear specifications ensure you get exactly what your analysis requires, saving time and improving accuracy.

Consider these contrasting examples:

Bad prompt

Claude, please Analyze Microsoft

This vague request could trigger retrieval of hundreds of data points across multiple years, making it difficult to identify relevant insights. Claude won't know whether you want valuation metrics, operational performance, or competitive positioning.

Good prompt

Using Daloopa, retrieve Microsoft's (MSFT) revenue, operating margin, and free cash flow for Q1 2023 through Q4 2024, then calculate year-over-year growth rates

This specific request identifies the data source, company ticker, exact metrics, time period, and desired calculations. Claude knows precisely what to retrieve and how to process it. Your prompts should include company tickers, exact metric names, specific time periods, and the desired output format.

Request Only Relevant Information

Financial integrations can pull extensive datasets covering hundreds of metrics across many years. Requesting everything available wastes time, increases processing complexity, and makes it harder to focus on what matters for your specific analysis. Targeted requests produce cleaner, more actionable results.

Bad prompt

Pull all financial data for Tesla, Ford, and GM

This request could return thousands of data points including irrelevant metrics, making it difficult to conduct focused analysis.

Good prompt

For Tesla (TSLA), Ford (F), and GM, retrieve only automotive revenue and gross margins for the last 4 quarters to compare operational efficiency

This focused request retrieves only the metrics needed for operational comparison. When crafting prompts, think about your analytical objective first, then request only the data that directly supports that analysis. This approach produces more manageable outputs and clearer insights.

Control Data Volume

Large data requests can slow down analysis and produce overwhelming outputs that are difficult to interpret. Managing scope ensures Claude can process requests efficiently and present results in digestible formats. This is particularly important when working with multiple companies or extended time periods.

Bad prompt

Get all available historical data for the entire S&P 500

This request is likely to fail or produce unusable results due to the sheer volume of data involved.

Good prompt

Retrieve the last 8 quarters of revenue and EBITDA margin for these 5 software companies: CRM, NOW, WDAY, TEAM, and ZM

This manageable request focuses on a specific peer group with defined metrics and a reasonable time frame. As a general guideline, limit requests to 3-5 companies for detailed analysis, request specific line items rather than entire financial statements, and use date ranges that match your analytical needs rather than requesting all available history.

Structuring Complex Analyses

Request Analysis Plans First

Complex financial analyses involve multiple steps, data sources, and assumptions. Having Claude outline the approach first lets you catch potential issues before time is spent on calculations. This is especially valuable for valuations, modeling, or multi-company comparisons where methodology choices significantly impact results. A clear plan also ensures alignment between your expectations and Claude's intended approach.

Bad prompt

Do a complete valuation analysis of Netflix

This open-ended request leaves too many decisions to Claude, potentially resulting in an analysis that doesn't match your requirements or uses inappropriate assumptions.

Good prompt

Create a plan for valuing Netflix (NFLX) using DCF methodology. List the data you'll need, calculations you'll perform, and assumptions you'll make. Let me review before you proceed.

This approach gives you visibility into the planned methodology before execution begins. You can review the data sources Claude intends to use, verify that key assumptions are reasonable, identify any missing components, and adjust the approach before investing time in detailed calculations. This preliminary review often catches issues that would be costly to fix after the analysis is complete.

Use Step-by-Step Approaches

Breaking complex analyses into discrete steps provides transparency into Claude's process and allows for course correction. You can verify data accuracy, check calculations, and adjust methodology between steps rather than discovering issues only in final results. This approach is particularly valuable when working with multiple data sources or when calculations build upon each other.

Bad prompt

Compare these 5 companies and tell me which is best

This request produces a black-box analysis where you can't verify the underlying data or logic.

Good prompt

Let's analyze these companies step by step. First, pull their P/E ratios. Show me the results before proceeding to the next metric.

This incremental approach allows you to catch errors early, adjust the analysis based on initial findings, understand Claude's reasoning at each stage, and verify data accuracy before it's used in calculations. Each step becomes a checkpoint where you can ensure the analysis remains on track.

Build Incrementally

Starting with data retrieval before moving to analysis ensures you're working with accurate, complete information. This approach prevents wasted effort on calculations using incomplete data and helps identify data gaps before they affect conclusions. It also allows you to adjust your analysis based on what data is actually available.

A typical incremental workflow might look like this:

First, retrieve Amazon's segment revenue for the last 8 quarters and show me what's available

Now calculate the growth rate for AWS specifically

Finally, compare AWS growth to Azure's growth over the same period

Each step builds on the previous one, ensuring that you have the necessary foundation before proceeding. This method is particularly useful when exploring unfamiliar companies or sectors where you may not know exactly what data is available until you start the analysis.

Common Issues and Solutions

Data Availability Challenges

Issue: Requesting data that doesn't exist or isn't available through current integrations can derail your analysis.

Solution: Start by asking what's available. For example: "What operational metrics does Daloopa have for Spotify?" This preliminary check prevents building analyses around unavailable data.

Different companies report different metrics, and not all historical data may be available. Confirming availability upfront saves time and allows you to adjust your analytical approach based on what data is actually accessible.

Scope Management

Issue: Requesting analysis of 50+ companies at once can produce overwhelming results or cause the analysis to fail entirely.

Solution: Break large analyses into smaller groups of 5-10 companies, then combine the results.

For example, instead of "Analyze all REITs," try being more specific: "Analyze these 5 industrial REITs first: PLD, DRE, FR, TRNO, STAG." After reviewing the initial results, you can proceed with additional groups. This approach ensures each batch receives thorough analysis and allows you to refine your criteria based on initial findings.

Ambiguous Requests

Issue: Terms like "good companies" or "strong performance" mean different things to different analysts and can lead to results that don't match your criteria.

Solution: Define your criteria explicitly using quantitative thresholds.

Here's an example:

Bad prompt

Find me good value stocks

Good prompt

Find companies with P/E below 15, positive free cash flow, and revenue growth above 5%

The specific criteria ensure Claude identifies companies that match your investment philosophy and screening parameters. This precision is particularly important when building screens or identifying investment candidates.

Tips for Efficient Prompting

  • State your end goal upfront so Claude can suggest appropriate approaches.
  • Use consistent terminology throughout your analysis.
  • Save successful prompt templates for recurring analyses.
  • Start with smaller test requests before scaling up.
  • Name the specific data source in your prompts (Daloopa, Kensho/S&P Global).
  • Consider data freshness - specify if you need latest available or specific historical data.
  • Include output format preferences (table, bullet points, narrative).
  • Request source citations when accuracy is critical.
  • For recurring analyses, establish a consistent prompt structure you can reuse.

These strategies help you get the most value from Claude's financial analysis capabilities while avoiding common pitfalls. As you develop experience with the system, you'll identify prompt patterns that work well for your specific analytical needs.