Loading

Refining a PowerPoint with Claude

Claude for PowerPoint lets you refine and elevate slides without leaving the app. This video shows how to use Claude's built-in chat interface to add new slides, edit individual sections and elements, and transform text-heavy slides into native PowerPoint visuals and charts.

7 minClaude for PowerPoint
Loading

Refining a PowerPoint with Claude · 7 min

In a previous video, we used Claude to build a complete presentation from a single prompt. Now let's go further. Adding new sections, making targeted edits, transforming bullet-heavy slides into visuals, and even creating native charts.

Our fintech assessment mentions AI multiple times, but there's no dedicated slide that pulls all of this together. Let's tell Claude to add a new slide that brings these ideas together. We'll ask it to ask questions as needed to fit in our new slide. That last sentence triggers Claude to think before building. Instead of generating the slide immediately, Claude reads the existing content, considers what's missing, and asks clarifying questions first, like which AI native players to feature, or how technical the slide should be relative to the rest of the deck. Once you've answered, Claude generates the slide with your input already factored in. It pulls the growth data from the existing slides and organizes the application areas into a structured format. The fonts, colors, and spacing match the rest of the deck. The new slide fits seamlessly into the flow.

If we want to adjust it, we can select the slide and say, "Add a data point about how AI is reducing fraud losses for neobanks specifically." Claude adds the bullet to the selected slide without touching anything else. It places the new content in the correct text box and matches the existing formatting. Claude also tells you where it sourced the additional data. This is a common workflow. You notice a gap in your argument, and instead of switching to a browser to draft text and manually formatting a new slide, you describe what's missing and Claude fills it in.

Claude knows which slide and object you have selected. This makes targeted edits fast. The regulatory landscape slide is the densest in the deck. It has four subsections, each with nested bullets covering open banking, real-time payments, digital assets, and compliance. That's a lot to process on screen. Let's select just the compliance and data governance section. We'll tell Claude, "Simplify this section." "It currently lists DORA, GDPR, the RegTech market figure, and regulatory sandboxes. Condense it into one line that captures the key point." Claude rewrites that section in one line. The other three sections on the slide stay untouched. Claude only modified the content we selected.

We can also make precise changes to individual elements. The slide title reads 'Regulatory Landscape,' which is generic. We can select the title and say, "Make this title more specific to the story we're telling." Claude changes it to 'Regulation as a Growth Catalyst.' The body content stays the same. This kind of precision matters when you're polishing a deck for a specific audience. You don't want to regenerate an entire slide to fix one headline or tighten one paragraph. Claude lets you work at the level of individual objects, the same way you'd edit manually, but faster.

Bullet-heavy slides are one of the most common presentation problems. Claude can convert them into native PowerPoint visuals. The emerging trend slide has four sections, each with nested bullet points. We can tell Claude, "Convert the slide into a visual layout with four blocks, one per trend. Each block should have the trend name, the key metric or growth figure, and one sentence on why it matters." Claude produces a layout with four evenly spaced content blocks using the template's color scheme and fonts. Each block highlights the trend name as a subheading, pulls the most important number, such as the 8.4 billion to 69.3 billion by 2032 for AI, and adds a concise description. The dense bullet list is now a scannable visual. These are native PowerPoint shapes and text boxes, not a static image. You can move, resize, recolor, and edit each element individually. The difference between a slide full of bullets and a slide with a clear visual structure is often the difference between an audience that follows your argument and one that checks their email. Claude makes that conversion fast.

Claude can also generate native PowerPoint charts from data already in your deck or from data you describe. The competitive landscape slide currently presents five companies in a table. Tables are useful for reference, but they don't show relative positioning at a glance. We can ask Claude, "Turn this table into a two-by-two matrix with revenue scale on the x-axis and growth rate on the y-axis." "Plot each company based on the data in the table." "Create icons for each company." Claude builds a quadrant chart using native shapes and positioned labels. Everything is native and editable. You can reposition labels, adjust axes, or add a new company without rebuilding the visual.

Now let's look at the regional landscape slide. It currently shows a bar chart with market share percentages and CAGR figures for four regions. The problem is that the chart only visualizes one dimension, share, while the growth rates sit in the legend text. The most interesting insight, that 'rest of world' has the smallest share but the highest growth rate, is hard to spot. Let's tell Claude, "This chart is trying to show two things at once, market share and growth rate." "Replace it with a visualization that makes both dimensions clear." "I want the audience to immediately see which regions are large today versus which are growing fastest." Claude replaces the bar chart with a clustered horizontal bar chart. The bars are scaled proportionally, so the contrast is immediate. The audience can now see both dimensions at once without reading legend text. The chart is native and editable. You can reposition elements, adjust colors, or restyle the labels directly in PowerPoint.

From adding sections, to reshaping slides, to building charts, Claude handles the heavy lifting so you can focus on the story your deck needs to tell.