Loading

Scaling workflows with Claude at your organization

A playbook for rolling out Claude across your organization.

15 minClaude

The scaling mindset

Skills, plugins, and connectors compose into an operating model that transforms work across departments. Once Claude is set up and you're ready to roll it out to your teams, the question becomes: "we've deployed Claude, now how do we think about building and governing the workflows that make it valuable?"

The organizations getting the most from AI aren't the ones with the best prompts — they're the ones that treat adoption as an organizational design problem.

A rollout like this runs on one discipline: deciding which steps of each workflow admins own, which champions own, and which Claude runs on its own, then moving that boundary on evidence. Where a workflow's output proves reliable, Claude's share widens; where errors appear, a person takes the step back.

You are the director of this rollout, and that ownership does not transfer because the work is automated. When a champion publishes a skill or a scheduled task posts a digest to a shared channel, someone at your org owns that output: they can explain it, defend it, and fix it. AI changes how the work gets produced; accountability for it stays with your people.

Who this is for: Admins, AI CoE leaders, transformation teams and department leads — anyone responsible for making Claude work across the org. You won't build every workflow yourself — that happens through internal champions and power users who build for their teams. Your job is strategy, champion selection, and enablement.

Building blocks

ComponentWhat it doesHelp center
ConnectorsMake your data accessible to Claude. Give Claude access to tools your teams use — Google Drive, Slack, Salesforce, GitHub, etc.Connectors
SkillsInstructions that tell Claude how to do a specific task — skills work for simple tasks and multi-step workflows.Skills
PluginsPackages of skills + connectors, distributed to specific teams or your whole org.Plugins
Scheduled tasksSave a prompt and Claude runs it on a schedule (hourly, daily, weekly, weekdays, or on-demand) with access to everything a regular task does: connected tools, skills, and installed plugins, plus files on your computer while the Claude desktop app is open. Daily reports, weekly digests, recurring data pulls.Scheduled tasks

Connector plus skill equals plugin, an installable bundle; scheduled tasks run any combination on a recurring cadence.

How the components fit together

Here's how skills, connectors and plugins combine for a single finance workflow:

A finance team member asks Claude to reconcile the December cash account. The Finance plugin is installed, so Claude loads the reconciliation skill (step-by-step instructions for matching GL to bank). The data-warehouse connector retrieves the trial balance and transactions. Claude runs the comparison, flags discrepancies, and writes the workpaper back. One request, three pieces: connector feeds it data, skill directs Claude, plugin delivers it.

Skill flywheel: from individual to the organization

Skills, connectors and plugins scale beyond unique workflows for individuals. Taking finance as an example, here's the typical flow for individual expertise to become an organizational capability:

  1. Build: An FP&A manager may workshop and build a skill to pull monthly variance reports, including instructions on how to analyze revenue. The manager shares the skill with teammates.
  2. Vet: They give it to a few FP&A analysts to test, screen and make sure the skill is effective and safe.
  3. Promote: Once vetted, the finance champion promotes it to the Finance team plugin which ensures distribution to every finance teammate. Now, every FP&A analyst can run the variance skill, or schedule a prompt that runs it on a cadence.
  4. Spread: Throughout the department, the goal is to form a mature library of vetted skills: Accounting builds skills for completing journal entries, Treasury for completing daily cash management. They all get screened and approved by a department champion or admin.

Skills and plugins can drive horizontal workflows across your org, too. For example, an org-wide branding skill released by the design team could be provisioned by admins for every user of Claude. Now when the Finance team creates charts, they always abide by the Org's branding skill guidelines. Other workflows that cut across departments include Performance review skills that help managers draft self-reviews or compile peer feedback or a Company wiki built by connecting Claude to your knowledge base paired with skills that know how to search and synthesize it.

That's the flywheel — personal expertise becoming organizational capability, and org capabilities and best-practices getting distributed across teams.

2. Choosing a governance posture

Workflows scale when skills get distributed through departments and surface to the rest of the organization. Governance posture is your stance on how freely that movement happens.

Your governance posture determines which of these paths are open. Think through the right skill and plugin management approach for your org as you select initial settings.

PostureWhat it meansSkill and plugin policy settings (Organization settings)
Admin curatedAdmins provision; users consume
Users can't create personal skills. Peer-to-peer and peer-to-org sharing are both disabled.

Skills and plugins come from admins only.
Skills: On
User-created skills: Off
Skill sharing: Off
Publishing: Off
Guided creationUsers create and share skills peer-to-peer; champions promote to plugins.

Users can create personal skills and share skills and their own plugins with peers.

Sharing disabled peer-to-org. Champions review and promote the best skills to team plugins.
Skills: On
User-created skills: On
Skill sharing: On
Publishing: Off
Fully openUsers create and share with each other and org-wide; admins monitor and curate plugins.

Users can create personal skills and share skills and their own plugins with peers and the org.

Admins monitor skill adoption and usage. Champions run quarterly skill reviews.
Skills: On
User-created skills: On
Skill sharing: On
Publishing: Open

Posture isn't one switch. It's three org-level settings in Organization settings > Plugins & skills (Policy tab), plus how you scope plugins:

  • User-created skills — can users build their own?
  • Skill sharing — can users hand a skill or plugin they made to a teammate?
  • Publishing — can users publish to the org library: not at all ("Off"), once an owner, or anyone whose role has Libraries set to "Can manage", approves each submission ("Requires review"), or freely ("Open")?
  • Plugin group access — which groups see / auto-install each plugin?

Plugin sharing to groups allows Admins to override a plugin's org-wide availability for specific groups, further scoping plugin access — e.g. make a plugin available only to the Legal group, or auto-install it for Engineering while keeping it hidden from everyone else.

Governance posture does not currently control Connector access. Connectors are org-wide on/off and, on Enterprise plans, scoped per group through custom roles. RBAC governs capability access (Cowork, Code, etc.), including who can create and share skills, within the org-level settings above.

For how admins distribute skills and plugins (admin-provisioned skills, group-scoped plugins, GitHub-synced marketplace), see Provision and manage skills for your org, Manage plugins for your organization, and Customize plugin access by group.

3. Champion model

Champions are enthusiastic adopters who can help drive peer adoption across their teams. They will be participants in your pilot if you run one, and play a key role in your rollout. Champions are the people who will test workflows, demo at workshops, maintain plugins, and drive adoption within their departments.

Who makes a good champion:

  • A power user who is already getting value from AI tools - whether Claude or otherwise
  • Willing to build and experiment for their teams
  • Trusted by admins to help gather departmental feedback and surface blockers

How to find champions:

  • Usage analytics are a great signal for discovering champions. Anthropic provides per-user activity data which will help uncover power users early on.
  • Ask function leads to nominate
  • Target ratio 1 champion per 25–50 users
  • Mix technical and non-technical users across different departments
  • Include enthusiasts and sceptics; an all-enthusiastic pilot gives false positives

What to give champions:

  • Permission to create Skills and consider turning on peer-to-peer Skill sharing for pilot group
  • A 30-minute orientation on skills, plugins, and the governance model you're using
  • A channel (Slack channel, Teams group) where champions across departments can share what's working
  • Access to Anthropic's pre-built plugins as starting points
  • Recognition for their contributions to the rollout

What to expect from champions:

  • Build 2–3 starter skills for their team
  • Help their teams audit workflows and generate use case ideas
  • Run a skills workshop for their team
  • Own and maintain their department's plugins; identify the need for sub-team plugins (ex. Marketing vs. Demand Gen)
  • Surface what's working and what's not in the champions channel
  • Do a quarterly curation review of their department's skills

4. Rollout phases

The organizations that see the fastest, deepest value invest in readiness, curate first experiences, and govern deliberately by following these five principles.

  • Executive sponsorship: Visible and sustained — not just a kickoff email.
  • Curated first experiences: Guide users to high-value use cases, not blind experimentation.
  • Connectors enabled early: The aha moment arrives faster when Claude reaches existing tools.
  • Champion network first: Every team needs someone who can demo, troubleshoot, and evangelize.
  • Governance defined upfront: Connector approval, skill creation, and access policies from Day 1.

Here's what a typical rollout looks like. Adapt the pace to your org. Note that the phases below assume Setup and Configuration steps from the Claude Enterprise Administrator Guide are complete.

Phase 1: Pilot

Goal: Validate your configuration and produce the first proof points with a small group of champions.

Admins and AI transformation teams own:

  • Recruit 1–2 champions per pilot department. Follow criteria in Section 3.
  • Enable initial connectors org-wide; sequence security review by risk tier (read-only first is common)
  • Set initial governance posture for the pilot group based on strategy for skill and plugin sharing across your org
  • Define 2–3 success metrics upfront and stand up feedback loops (pulse survey, dashboard review, escalation paths for feedback)
  • Announce launch, initial connectors and enablement opportunities to the pilot group

Champions own:

  • Install and try Anthropic's pre-built function plugins for their department
  • Build 2–3 starter skills for their own work
  • Report what's working / blocked in the champions channel

Exit when ready:

  • >70% weekly active users by week 4
  • Each pilot department has multiple repeatable use cases validated and documented
  • Champions are willing and briefed to run a workshop for their teams

What changes between pilot and broad rollout is usually the governance posture, new connectors cleared by security, and new departments onboarding with their own champions.

Phase 2: Expansion

Goal: Turn pilot proof points into department-level adoption — the skill flywheel starts here.

Admins and AI transformation teams own:

  • Open access to the next wave of departments; onboard their champions
  • Clear the next tier of connectors through security
  • Revisit governance posture with pilot evidence (most orgs loosen here)
  • Stand up self-service resources and a tiered support path (champion → program team → Anthropic)
  • Watch spend patterns and adjust controls

Champions own:

  • Run a skills workshop for their department (format → Section 5)
  • Surface team-built skills; promote the best into the department plugin
  • Share wins cross-department in the champions channel

Exit when:

  • Every onboarded department has a maintained plugin with a named owner
  • Workshop run in each department; majority of attendees built or adopted a skill
  • Connector and governance requests are flowing through a defined process

Phase 3: Scale and Monitor

Goal: Reach remaining departments and shift from launch mode to operating rhythm.

Admins and AI transformation teams own:

  • Roll the workshop motion to remaining departments
  • Establish cadences: monthly champion check-in, quarterly governance review
  • Stand up (or formalize) an AI Enablement CoE to own the skill library and advanced capabilities
  • Move measurement from activity (WAU, sessions) to outcomes (time saved, use-case ROI); report quarterly

Champions own:

  • Quarterly curation: surface the best skills from their teams, promote winners to plugins, archive stale skills, merge duplicates
  • Onboard replacement champions as people rotate
  • Building plugins and skills enablement into new-hire onboarding

You're in steady state when:

  • Every major department has an owned plugin and an active champion
  • New skills are entering the library faster from champions than from the program team
  • Quarterly ROI reporting is running based on business value, not just time-save

The habit worth keeping past this rollout is reassignment. Every quarter, and every time a champion moves teams, ask who owns each plugin and each scheduled task now, and move that ownership on purpose. Widen what Claude runs on its own where the output has earned it; pull a task back to a person where it hasn't. The split you drew at pilot is a starting point you'll keep redrawing as the evidence comes in.

Pitfalls to avoid:

  • Launch ≠ enablement. IT flipping the switch and sending an email isn't a rollout. Treat a Claude rollout as a program requiring change management.
  • First-impression failure. Unguided experimentation underwhelms — curate starter use cases per role and have champions lead first sessions.
  • The chat trap. Users default to short prompts with no connectors. Enablement must demo delegation side-by-side with chat. Push users to authenticate connectors when they get provisioned.
  • Treating config as permanent. Plan to revisit connectors and posture with usage evidence; a working proof point de-risks the next approval better than another security review.

Only measuring time-saved or login counts. Consider what ROI on Claude means for your business. Define outcome-based measures including net new work completed and qualitative feedback on use cases in addition to productivity measurement.

5. Enablement methods

Claude training should be hands-on-keyboard when possible — the value shows up in doing, not watching. But "training" is really three different jobs depending on where a user is in their journey. Reference Anthropics researched-backed AI Fluency principles when designing enablement for your teams.

Enablement follows a natural progression: users start by completing a single task with a connector, then build competence with skills and plugins, then reach the point where Claude runs workflows for them automatically.

Phase 1: Activation (first prompt to first skill)

Get every user from zero to their first successful task with a connector.

  • Curated first session per role. Don't hand people a blank page. Share a one-pager or distribute a skill that describes "your first 3 tasks as a [sales rep / PM / analyst]."
  • Connector authentication moment. Until users authenticate their connectors, Claude can't reach the tools and data their work depends on. Don't leave this to chance: a 10-min calendar hold on launch day, or have a rotation of teammates available for setup assistance.
  • Side-by-side demo. The champion shows the same task done as a short prompt with no connectors vs. a delegated task with connectors. Same input, different output.
  • 1:many Claude training. Introduce skills, connectors, plugins and recurring tasks following the curriculum outlined in Introduction to Claude Cowork

Phase 2: Enablement (connectors, skills, and real workflows)

Shift from first success to repeatable competence. Every user gets at least one skill they rely on and at least one plugin installed.

  • Skills workshop. The centerpiece of an enablement motion. A hands-on session where every attendee builds at least one skill for their actual work. Champions run one per department during Phases 2–3. See What are Skills?.
  • Plugin activation push. Users who install a plugin and run its skills early learn Claude faster. Ensure relevant plugins are available coming out of the Pilot, and include directions on how to use plugins in launch comms. See Manage plugins for your organization.
  • Weekly office hours. 30-min drop-in where the champion screen-shares, unblocks stuck users, and demos new skills.
  • Skill of the week. Team posts one skill in the team channel with a short video of it running on real work. Skills provide inspiration for cross-functional teams.
  • Champion demo days. Cross-department show-and-tell on a monthly cadence. A sales champion demos their call-prep skill; an engineer demos their incident postmortem drafter. This is how ideas cross silos.

Phase 3: Habit (automation and steady state)

Lasting adoption means Claude is already running when users sit down in the morning.

  • Get everyone one scheduled task. Once a user has a daily pipeline digest or weekly report landing automatically, Claude comes to them. Run this one yourself before you ask champions to teach it. Ask Claude:

    Set up a scheduled task for every weekday at 8am: pull our open pipeline from the connected CRM, summarize the deals that changed stage yesterday, and post the digest to our team channel.

    A scheduled task runs with the same access as any other task, so whatever it produces lands in your real tools. Before rolling the habit out, check the result the way you'd check a new hire's first report: open the channel after the first run and confirm the digest is there, covers yesterday's changes, and reads the way your team expects. A task that runs on time but posts the wrong summary is one your team will quietly stop trusting. See Scheduled tasks.

  • Embed in existing rituals. The standard for a weekly pipeline review becomes the Claude-generated digest. The standard for a monthly board deck becomes a Claude-assembled first draft. Attach Claude to existing working rhythms.

Bake into new-hire onboarding. Include Claude in Day-1 checklist: install the desktop app (if their work needs files and applications on their computer, or if your organization requires it), authenticate 3 connectors, install the department plugin, run its flagship skill. See Installing Claude Desktop.

6. FAQ

Can I control which connectors specific users see? Yes, on Enterprise plans. Users on a custom role see only the connectors their roles include; users on a built-in role see every connector enabled org-wide.

If I enable a connector, does Claude automatically access everyone's data? No. Connectors use a three-gate model: an admin enables the connector org-wide, the user's role includes it, and each user links their own account, unless you set up managed authorization through your identity provider. Claude can only access data within that user's existing permissions.

Can users share skills that include API keys or credentials? Skills should never contain credentials. If a skill needs authenticated access, it should use a connector. Include this in your champion training and skill-vetting process. We recommend creating a skill-audit skill that runs standard checks before approving skills for org-wide distribution or inclusion in plugins.

How do I prevent people from creating duplicate or low-quality skills? Namespace by department, run quarterly curation reviews, and use the champion model. The guided-creation posture is the best balance for most teams — people can create freely, but promotion to org level goes through a review.

How do plugins sync with version control? Plugins support GitHub sync. Connect a private GitHub repo as a plugin marketplace. Changes merge through your normal PR process and auto-sync to users. See Manage plugins for your organization for repo structure details.

What's the difference between a skill and a scheduled task? A skill runs when someone triggers it. A scheduled task is a saved prompt that Claude runs automatically on a schedule, with the same access as any other task. Users set one up by giving a prompt and picking a schedule under Scheduled in the sidebar, or by asking Claude. A natural-language request like "every day at 6am" is enough to create one, and most scheduled tasks get created that way. Common use: a daily pipeline digest that runs every morning at 8am and posts to Slack.

Where do I go for help with desktop app installation or connector setup? See the Claude Enterprise Administrator Guide, which links to the desktop app deployment and connector setup articles.

Further reading: Claude Cowork Enterprise Admin Guide ·Provision and manage Skills for your organization · Manage plugins for your organization · Schedule recurring tasks in Claude Cowork · Deploying Claude Enterprise with confidence