Loading

Send Claude the whole conversation with each new message

Save every message in a list and send Claude the whole list, so Claude always knows what's been said.

5 minClaude Platform

When people chat with Claude in your app, they expect Claude to remember what they've said. But the Claude API doesn't remember earlier messages. So your app needs to send Claude the whole conversation with each new message.

For example, an online clothing shop's app lets customers ask Claude about returns. Here's a chat with a customer named Leo, who wants to return a rain jacket:

Loading

If the app sent only Leo's question, Claude wouldn't know what "it" means.

To help Claude remember a conversation, save every message in a list. Send Claude the whole list with each new message, and don't change what's already in the list.

Save the conversation in a list

Your app keeps one list of messages for each conversation. When someone writes a new message, your app does two things. Here's what the shop's app does when Leo asks, "Can I still return it?"

Loading

In the shop's app, the list is named history, and a function named ask does both things. Click any part of the code to see what that part does:

Loading

To try the ask function, put these setup lines at the top of your file:

python
import anthropic

client = anthropic.Anthropic()
SYSTEM_PROMPT = ("You answer questions about returns for a clothing shop. "
                 "Unworn items can be returned within 30 days of delivery.")

Leo's conversation starts with an empty list. Then the app calls ask each time Leo writes:

python
history = []

ask(history, "My rain jacket from order 4821 was delivered on November 2. "
             "It's unworn, but a size too small.")
response = ask(history, "Can I still return it?")

If you don't want to send the whole conversation every time, try message threads, a beta feature.

Save all of Claude's reply

Claude's reply can include more than the answer that people read. The reply comes in pieces called blocks, and two kinds are common:

  • Thinking blocks contain Claude's thinking before the answer. With Claude Opus 5.6, the blocks look empty by default, but they still contain the full thinking in encrypted form.
  • Text blocks contain the answer.

Save every block exactly as Claude sent it, even the blocks that look empty. When your app sends the thinking blocks back with the next message, Claude can build on that thinking.

The ask function saves every block, because response.content is Claude's whole reply. To show people only the answer, pick out the text blocks:

python
for block in response.content:
    if block.type == "text":
        print(block.text)

Don't change what you've already sent

During a conversation, keep three things the same:

  • Every message in the list, including Claude's replies
  • The system prompt
  • Any tools, which are functions that Claude can use

If your app changes one of these, Claude's saved thinking no longer matches the conversation. On some models, including Claude Opus 5.6, the API can then return a 400 error instead of a reply. If your app needs to change one of these, see what to do instead.

If an earlier message is wrong, put the correction in the next message. For example, Leo might realize that he gave the wrong order number. The app keeps Leo's first message as it is, and Leo gives the right number in his next message.