Loading

Set up Claude in Amazon Bedrock

Get a first reply from Claude in Amazon Bedrock, with the usage billed to your own AWS account.

25 minClaude Platform

With Claude in Amazon Bedrock, you call Claude from your own AWS account. You use your AWS sign-in, and the usage goes on your AWS bill. One short Python file gets you a first reply from Claude. You don't need an Anthropic API key.

Amazon Bedrock gives your code two web addresses for reaching Claude, called endpoints. This page uses the one named bedrock-mantle. If you're building a new app, consider the other one, bedrock-runtime, first. AWS recommends it for most new apps, and some Claude models are available only there.

Before you start, you need an AWS account, Python 3.10 or later, and the AWS CLI. The AWS CLI is the tool for using AWS from a terminal.

Get permission to call Claude

On this page, you sign in as a role to call Claude. A role is a set of permissions in an AWS account. That role is created in IAM Identity Center, AWS's service for signing in. IAM Identity Center is also where you sign in as that role.

The steps below are for whoever administers your AWS account, so if that isn't you, send these steps to your admin. If you've never set up IAM Identity Center, start with AWS's getting started guide for IAM Identity Center.

  1. Create a permission set. A permission set holds the policies that list what a role may do. Follow AWS's steps to create a permission set. Add to it the AWS managed policy AmazonBedrockMantleInferenceAccess, which AWS provides to allow calls to Claude in Amazon Bedrock.

  2. Add these permissions for AWS Marketplace, AWS's store, to the same permission set.

    • aws-marketplace:Subscribe
    • aws-marketplace:Unsubscribe
    • aws-marketplace:ViewSubscriptions

    The first call to each Claude model in an account can start a subscription to that model through AWS Marketplace, and that call needs these permissions. The account also needs a payment method set up for AWS Marketplace purchases. These permissions are needed only for a model's first use in an account, so you can remove them from the permission set once the subscription to each model the account will use is complete.

  3. Assign the permission set to the person who will call Claude. Do this in the AWS account they'll call Claude from, following AWS's steps to assign access to AWS accounts. Assigning it creates the role in that account, named after the permission set.

Sign in from your terminal

Ask your admin for the details you need to sign in:

  • The AWS account to use.
  • The name of the role.
  • The IAM Identity Center start URL, the web address where you sign in.
  • The AWS Region that hosts IAM Identity Center. A Region is one of the places where AWS runs its services.

You sign in as the role with the AWS CLI. If you don't have it yet, install the AWS CLI first. Then work through these steps in order.

  1. Set up a sign-in profile. A profile is a named set of sign-in settings that the CLI saves. Run this command:

    bash
    aws configure sso

    It asks its questions one at a time. Answer the first ones like this:

    1. For the session name, enter any short name, such as my-sso.
    2. For the start URL, enter the one your admin gave you.
    3. For the Region that hosts IAM Identity Center, enter the one your admin gave you.
    4. For the registration scopes, enter sso:account:access.

    Next the command opens your browser, and you sign in there. If the browser doesn't open, follow the instructions the command prints. When the command lists AWS accounts and then roles, pick the account and the role your admin named.

    At the end it asks for these settings:

    1. For the profile's Region, enter us-east-1, which is US East (N. Virginia).
    2. For the output format, enter json.
    3. For the profile name, enter default. The CLI uses the default profile when a command doesn't name one, so the commands below run as written.
  2. Sign in.

    bash
    aws sso login

    Your browser opens. Finish signing in there, and the terminal prints a line that starts "Successfully logged into Start URL". The CLI now holds your credentials. Credentials are short-lived keys that prove to AWS who you are. When they expire, run this command again.

  3. Check which account and role you're signed in as.

    bash
    aws sts get-caller-identity

    In the output, Account should be the ID of your AWS account. Arn is AWS's full name for the role you're signed in as, and it should include the name of the role you picked. If either is wrong, run aws configure sso again and pick the right account and role.

Get a first reply

Now send Claude one request from Python.

  1. Install Anthropic's Python SDK, with its Amazon Bedrock support. The SDK is Anthropic's library for calling Claude from code.

    bash
    pip install -U "anthropic[bedrock]"
  2. Save this file as first_reply.py.

    python
    from anthropic import (
        AnthropicBedrockMantle,
    )
    
    client = AnthropicBedrockMantle(
        aws_region="us-east-1",
    )
    
    message = client.messages.create(
        model="anthropic.claude-sonnet-5",
        max_tokens=1024,
        messages=[{
            "role": "user",
            "content": "Hello, Claude",
        }],
    )
    
    for block in message.content:
        if block.type == "text":
            print(block.text)

    The file creates a client, the object your code sends requests through. The client is for Claude in Amazon Bedrock in us-east-1, the Region you gave your profile.

    The client finds your AWS credentials by itself, including the ones from your IAM Identity Center sign-in, so no key goes in the file.

    The file then sends one message, "Hello, Claude", to Claude Sonnet 5. The model line names that model by its model ID. Last, the file prints the text of Claude's reply.

  3. Run the file.

    bash
    python first_reply.py

    Claude's reply prints in your terminal. If Python stops with an error instead, go to "If the request fails" below.

  4. Check the account again. In the same terminal, run aws sts get-caller-identity. It shows which account and role you're signed in as. The usage goes on your AWS bill, so make sure the account is the one your admin named.

If the request fails

When a request fails, the SDK raises an error, which Python prints in the terminal. Look in that output for PermissionDeniedError or NotFoundError.

A permission error

PermissionDeniedError means AWS refused the request with status 403. A status is the number a server sends back to say how a request went. The credentials you sent aren't allowed to make this request. Try these fixes in order:

  1. Sign in again, because your sign-in may have expired. Run aws sso login, then run first_reply.py again.
  2. Ask your admin to check that the role and the account have everything listed under "Get permission to call Claude."
  3. If this is the first call to Claude Sonnet 5 in your account, wait 2 minutes after the permissions are in place, then run first_reply.py again. The subscription to the model can take up to 2 minutes to complete, and calls may be refused until it's done.

A not-found error

NotFoundError means AWS answered with status 404 and couldn't find something the request named. Check the model ID in first_reply.py. Model IDs in Claude in Amazon Bedrock start with anthropic., so it must read anthropic.claude-sonnet-5 exactly.

Any other error

Look up any other error on AWS's page of Amazon Bedrock error codes.

Where to go next

Next, take the course Claude Platform 101, which teaches building on the Claude Platform. Several of its lessons have Python samples that create their client with anthropic.Anthropic().

In those samples, use the import, the client line, and the model ID from first_reply.py instead. Some of the course's samples use features that Claude in Amazon Bedrock does not support, which the Claude in Amazon Bedrock docs page lists.