Claude Models on Google Cloud (Anthropic managed) lets you call Claude through your own Google Cloud project. Anthropic operates the Claude API. Google Cloud handles access, so you sign in with your Google credentials. Once the project is set up and your account has access, a first reply takes a few lines of Python. Claude Code can use the same project too, with three variables in its settings file.
Check which service you have
Google Cloud offers Claude as two services, and each has its own setup. The steps here are for Anthropic managed. The other service is Google managed, where Google operates Claude models as part of Google Cloud's Agent Platform. To tell which service you have, find something you already have in this table.
| What you already have | Your service |
|---|---|
The Python SDK client AnthropicGoogleCloud in your code | Anthropic managed |
The host claude.googleapis.com in your request URLs | Anthropic managed |
| The option labeled Anthropic managed, on the Claude Platform page(opens in new tab) of the Google Cloud console | Anthropic managed |
The Python SDK client AnthropicVertex in your code | Google managed |
An Agent Platform host, such as aiplatform.googleapis.com, in your request URLs | Google managed |
| Claude models, on the Model Garden page(opens in new tab) of the Google Cloud console | Google managed |
If what you have points to Google managed, follow Set up Claude on Google Cloud (Google managed)(opens in new tab) instead.
What you need, and what it costs
You need these before you start:
- A Google Cloud project.
- The gcloud CLI(opens in new tab), installed.
- Python 3.10 or later, if you'll call Claude from Python.
- Claude Code(opens in new tab), version 2.1.307 or later, if you'll use it. To check your version, run
claude --version, and to update, runclaude update.
If you've just installed the gcloud CLI, sign it in with gcloud auth login or gcloud init. That's the gcloud CLI's own login, and step 2 of "Give yourself access" needs it. Application Default Credentials, which the SDK client uses, are a separate sign-in that comes in step 3.
You don't need an Anthropic API key, because this service doesn't use API keys.
Usage is billed. Billing goes through Google Cloud Marketplace, so the charges appear on your Google Cloud bill and Anthropic doesn't send a separate invoice. What you use while you follow this page is billed too, including your Claude Code prompts.
The commands below use placeholder values. Replace my-project-id with your project ID, you@example.com with your Google account, and wrkspc_01AbCdEf23GhIj with your workspace ID, which the next section explains.
Get the project ready, once
Setup creates a new Anthropic organization for your Google Cloud project. It's separate from any Anthropic organization your company already has. The new organization starts with one workspace, the Default Workspace, and everyone who calls this service needs that workspace's ID.
An admin usually does this part. If yours already has, ask them for the workspace ID and go on to "Give yourself access."
If you have an existing discount, contact your Anthropic or Google Cloud account representative before you start. Discounts can't be applied to past usage.
Then follow the steps in Set up your account(opens in new tab) in the docs. That section lists the permissions you need. The steps take you from subscribing in Google Cloud Marketplace to copying the workspace ID, which starts with wrkspc_. Pass the ID on to your developers.
The Marketplace subscription is made once, so to add another project, repeat the steps in that project, starting from step 2. If a step fails, see troubleshooting account setup(opens in new tab).
Give yourself access
Each developer who calls Claude does these steps in their own terminal, in order. If you only want Claude Code, do steps 1 to 3, then go on to "Connect Claude Code." Claude Code reads your project ID and workspace ID from its own settings file.
-
Set your project in gcloud.
bashgcloud config set project my-project-idTo see the project gcloud is using, run
gcloud config get-value project. -
Grant your account
roles/claude.user. The identity that makes the calls needs this role on the project.bashgcloud projects add-iam-policy-binding \ my-project-id \ --member="user:you@example.com" \ --role="roles/claude.user"You need permission to change the project's IAM policy to run this command. Without it, ask your admin to run the command for your account.
-
Sign in with Application Default Credentials (ADC). The SDK client gets its Google access token from ADC. For local development, run this command:
bashgcloud auth application-default loginTo check that ADC works, run
gcloud auth application-default print-access-token. -
Set two environment variables. The SDK client needs your project ID and your workspace ID.
bashexport ANTHROPIC_GOOGLE_CLOUD_PROJECT="my-project-id" export ANTHROPIC_GOOGLE_CLOUD_WORKSPACE_ID="wrkspc_01AbCdEf23GhIj"
Get a first reply
One request from Python shows that the whole setup works. Stay in the terminal where you set the two variables.
-
Install the SDK with its Google Cloud extra.
bashpip install -U "anthropic[google_cloud]" -
Save this file as
first_reply.py. It creates the client, which resolves your Google credentials itself. Then it sends one request and prints what comes back.pythonfrom anthropic import AnthropicGoogleCloud client = AnthropicGoogleCloud() message = client.messages.create( model="claude-opus-5-5", max_tokens=1024, messages=[{ "role": "user", "content": "Hello, Claude", }], ) print(message) -
Run the file.
bashpython first_reply.pyThe whole message prints in your terminal, with Claude's reply in its
content. If you get an error instead, go to the next section.
Check that the reply came through the project you meant. The client reads the project ID from ANTHROPIC_GOOGLE_CLOUD_PROJECT. Run echo "$ANTHROPIC_GOOGLE_CLOUD_PROJECT" in the same terminal. The value should be the ID of the project that you or your admin got ready. The project set in gcloud can be a different one, so check the variable.
To see the same request without the SDK, read the cURL sample(opens in new tab).
If the first request fails
Two common errors are a permission error and a model that isn't available.
If the client says the workspace ID is missing, set both variables again in this terminal, as in step 4 of "Give yourself access." For rate limits, contact Anthropic Support(opens in new tab).
A permission error
Google Cloud returns an HTTP 403 error when the caller lacks permission. Check two things on the project you're calling:
claude.googleapis.comis enabled. Rungcloud services list --enabled --project=my-project-idand look for its name.- Your account has
roles/claude.userorroles/claude.admin.
A new grant or a newly enabled service can take a moment to apply. If both checks pass, wait a moment and run first_reply.py again.
A model that isn't available
You get an HTTP 404 not_found_error when you request a model that your Anthropic organization doesn't have access to. The SDK client raises it as NotFoundError. A model ID that doesn't exist gets the same error, so start by checking the model value in first_reply.py. You can look up the models and their IDs(opens in new tab), and Anthropic Support(opens in new tab) handles Claude itself, including models and API errors.
Run any Claude API sample
To run a Claude API sample on this service, replace its import and its client constructor. The model ID stays the same, because this service uses the same model IDs as the Claude API. A sample that uses a feature this service doesn't support won't run, so check the short list of features not supported(opens in new tab) first.
Say a sample written for the Claude API looks like this:
import anthropic
client = anthropic.Anthropic()
message = client.messages.create(
model="claude-opus-5-5",
max_tokens=1024,
messages=[{
"role": "user",
"content": "Hello, Claude",
}],
)
print(message)After the swap, only the import and the client have changed:
from anthropic import AnthropicGoogleCloud
client = AnthropicGoogleCloud()
message = client.messages.create(
model="claude-opus-5-5",
max_tokens=1024,
messages=[{
"role": "user",
"content": "Hello, Claude",
}],
)
print(message)The swap is enough because the new client takes care of what differs. A request to this service differs from a Claude API request in three ways.
| What differs | On Anthropic managed |
|---|---|
| Base URL | A project-scoped URL, in place of https://api.anthropic.com |
| Authentication | An Authorization: Bearer header with a Google access token. Don't send an x-api-key header. |
| Workspace | The workspace ID is part of the URL. Don't send an anthropic-workspace-id header. |
The client builds the base URL from your project, location, and workspace ID, in this shape:
https://claude.googleapis.com/v1/projects/{project}/locations/global/workspaces/{workspace}/invokeConnect Claude Code
Claude Code can reach Claude models through the same project. Its usage is billed through Google Cloud Marketplace, like any other request to this service. You don't need to log in to an Anthropic account, or to log out of one. To connect it, follow these steps in order.
-
Check your Google sign-in. Make sure that at step 3 of "Give yourself access" you signed in with the account that has
roles/claude.user, because Claude Code uses those Application Default Credentials. If you used another account, run that step's command again and sign in with the right one. -
Add three variables to your settings file. They go in the
envblock of your user settings file,~/.claude/settings.json. If the file already exists, keep its other settings and put the three variables in itsenvblock, adding the block if it has none. If the file doesn't exist, create it with this content, using your own project ID and workspace ID:json{ "env": { "CLAUDE_CODE_USE_ANTHROPIC_GOOGLE_CLOUD": "1", "ANTHROPIC_GOOGLE_CLOUD_PROJECT": "my-project-id", "ANTHROPIC_GOOGLE_CLOUD_WORKSPACE_ID": "wrkspc_01AbCdEf23GhIj" } }The first variable sends Claude Code's model requests to this service, and the other two name your project and workspace. For a team, put the same
envblock in a managed settings file on each developer's machine, as the docs on setting up Claude Code for a team(opens in new tab) explain. -
Start Claude Code and check the provider. Run
claude, then run/statusat the Claude Code prompt. TheAPI providerline containson Google Cloud. Check that theGCP projectandWorkspace IDlines show the IDs you just saved. If Claude Code asks you to log in, or/statusshows another provider or noAPI providerline, make the checks after these steps before you go on. -
Send Claude Code a prompt. A short one, such as
Hello, Claude, is enough. A reply confirms that your credentials and IAM role work. If you get an error instead, look up its message and fix in the Claude Code troubleshooting docs(opens in new tab). IfGOOGLE_APPLICATION_CREDENTIALSis set, Claude Code uses the file it names and ignores your sign-in, even when a reply comes back. In that case, exit Claude Code, rununset GOOGLE_APPLICATION_CREDENTIALSin the same terminal, and start it again.
If step 3 asked you to log in, or /status showed another provider or no API provider line, check these things:
CLAUDE_CODE_USE_ANTHROPIC_GOOGLE_CLOUDis1.claude --versionprints 2.1.307 or later. If it's older, runclaude update.CLAUDE_CODE_USE_BEDROCK,CLAUDE_CODE_USE_FOUNDRY, andCLAUDE_CODE_USE_ANTHROPIC_AWSaren't set. Remove them from your shell and your settings files(opens in new tab).CLAUDE_CODE_USE_VERTEX, the Google managed switch, can stay set.
After you change a variable, restart Claude Code.
When you need them, these topics are in the Claude Code docs:
- Pinning model versions(opens in new tab)
- Which Claude Code features work on this service(opens in new tab)
Where to go next
Take Claude Platform 101(opens in new tab) next. It teaches what messages, max_tokens, and models are. Then take Tool use with the Messages API(opens in new tab).
Whenever a sample, in these courses or in the docs, creates an anthropic.Anthropic() client, swap its import and client before you run it. Skip any step that gets or stores an API key or checks for credit, because this service doesn't use API keys and bills through Google Cloud. Some lessons use TypeScript, and the docs list the package and client for each language(opens in new tab).
For Claude Code, take Claude Code 101(opens in new tab), then Claude Code in action(opens in new tab). Skip any step that logs in to an Anthropic account, because Claude Code reaches Claude through your project.
When you need them, these topics are in the docs: