Loading

Structure a prompt with XML tags

Wrap each part of your prompt in a descriptive XML tag to help Claude tell the parts apart.

7 minClaude Platform

A prompt often has several parts, such as your instructions and a document for Claude to read. XML tags are labels in angle brackets, such as <new_policy>, that show Claude what each part is.

To see why tags help, pretend you're Claude. An online shop's app sends you this prompt:

text
Summarize the new text of our returns policy in two sentences for
the help center. The old text is there for background.

Returns are accepted within 30 days. Sale items can be returned for
store credit. Return shipping is free for members.
Returns are accepted within 45 days. Opened electronics can't be
returned. Refunds go to the original payment method.

Which policy is new? The prompt doesn't say, so you'd have to guess.

Claude can't tell either, so Claude might summarize both policies to be safe. Then customers who visit the help center would see two different deadlines for returning an item.

Now suppose the app wraps the old policy in <old_policy> tags and the new policy in <new_policy> tags. The tags tell Claude which policy is new, so Claude can summarize the right one.

Wrap each part of your prompt in its own XML tag, and name the tag for what's inside.

Add XML tags to a prompt

XML tags come in pairs. The opening tag, such as <new_policy>, goes before a part of your prompt. The closing tag, </new_policy>, goes after that part and has a slash before the name. Together, the two tags show Claude where that part starts and ends.

Tags are plain text, so you type them right into the prompt in your app's code. Here's how the online shop's app does that in Python:

python
prompt = f"""<instructions>
Summarize the new text of our returns policy in two sentences
for the help center. The old text is there for background.
</instructions>

<old_policy>
{old_policy}
</old_policy>

<new_policy>
{new_policy}
</new_policy>"""

This prompt has three parts: the instructions, the old policy, and the new policy. Each part gets its own pair of tags. Before sending the prompt, the app replaces {old_policy} and {new_policy} with the text of the two policies.

With the tags in place, Claude summarizes only the new policy:

text
You can return most items within 45 days of purchase, and refunds go
back to your original payment method. Opened electronics can't be
returned.

Below, try the prompt with tags and without them. Then swap the order of the policies to see whether Claude still summarizes the new one.

Loading

Choose names for your tags

There's no official list of tag names, so you choose your own. Each name should say what's inside the tag, so Claude knows what that part of the prompt is.

A name such as text_2 doesn't tell Claude much. Suppose the online shop's app puts the old policy in <text_1> tags and the new policy in <text_2> tags. Those tags show where each policy starts and ends, but the names don't say which policy is new. Claude has to guess again, and might start a reply with "I'm assuming Text 2 is the new policy." That guess is correct, but Claude's next guess might be wrong.

Quick check

A school's app asks Claude to give feedback on a student's essay. The prompt includes the student's essay and a sample essay that the teacher wrote. Which tags should the app put around the two essays?

Where to go next

Now you can add tags to a prompt of your own. Choose a prompt with at least two parts, such as your instructions and a document.

  1. Send the prompt without tags, and save Claude's reply.
  2. Wrap each part of the prompt in a tag that says what the part is. Leave the rest of the prompt as it is.
  3. Send the prompt again with the same text filled in, and compare the two replies. Check whether Claude mixed up any parts, such as by summarizing the wrong document.

If Claude doesn't mix up any parts in either reply, try a prompt with parts that are easier to confuse, such as two versions of the same document.

Claude's replies vary, so one comparison is only a start. To test your prompt many times, use an eval, which is a test that measures Claude's replies against goals you set. The Introduction to evals course shows you how.