Tag Claude(opens in new tab) in a thread and tell it what you want. It reads what it needs (the messages and files in that channel, plus any tools your team has connected), does the task, and posts the result in the same thread. Claude tags you back, so you stay in the conversation: read what it sent, reply with a change, or hand the thread to a teammate. Tagging is how most tasks start, though once Claude is active in a channel it can also pitch in on its own(opens in new tab) when it sees a way to help.
Most questions are answered in a few seconds. Bigger tasks, like drafting a doc or fixing a bug, take longer; Claude lets you know it's on it right away, often with a quick reaction, then works in the background and shows you its progress, so you're not sitting and waiting on it.
What to expect from Claude Tag
What you can ask for
Claude replies in whatever form fits the task. You'll see these in the examples below:
- A reply — A message in the thread, the same as any teammate's.
- A file or chart — Attached to the thread, with a note on the sources behind it.
- An interactive page — A page anyone with access to the channel can open; reply with a change and the same link updates.
- Something Claude keeps current — Any of these, updated in place over time so it stays current without anyone asking; good for a digest, an index, or a standing report.
- Work done in a connected tool — A pull request opened, a ticket filed, or a record updated, with the result posted back in the thread.
Where you work with Claude
In a channel, you're working in the open: whatever Claude posts, everyone in the channel reads. In your DM, you're working privately: only you see what Claude sends, and there it can also use the tools you've connected to your own account, like your calendar, email, or docs. Learn more about what Claude can access in each place(opens in new tab).
How you steer it
You or anyone on the team can shape how Claude works, just by asking. Put a task on a schedule(opens in new tab) so it runs on its own, like a recap every Monday morning. On a bigger task, Claude shows you its plan first, so you can adjust the approach up front and redirect it as it works. Tell it to do something differently and it remembers for next time(opens in new tab), so it fits your channel better the longer you work with it. And how proactive Claude is, from only replying when tagged to acting on its own, is a per-channel setting you can change by asking Claude in the channel(opens in new tab), unless an admin has locked it.
What works with no setup
These work the moment Claude is in your workspace, before you connect a single tool. Claude reads and uses what's already in the channel (the messages, the files, the discussion) to complete your task. Start here to see what Claude already understands about your work.
Keep up with busy channels
Claude reads through a thread or channels and tells you what matters, or finds the specific thing you need and shows where it came from.
Turn a discussion into real work
Claude turns the discussion you're having in the channel into something concrete to work from. Take it from there yourself, or keep working on it with Claude in the thread.
Hand off the ongoing work
You set these up once and Claude runs them on its own(opens in new tab) until you stop it.
Connect the tools you already work in
So far Claude has worked from what's in the channel. When your admin connects a tool to a channel(opens in new tab) (your codebase, your CRM, your data warehouse, your tracker) Claude can read from that tool and act in it, from the same thread.
With both your channel's past work and your connected tools, Claude does the work with an understanding of your channel(opens in new tab), not as a generic assistant. To see what it can reach at any time, just ask: @Claude what tools can you use in this channel?
In an engineering channel
With your codebase connected, Claude reads code, writes fixes, and opens pull requests under its own account, reporting each step back into the thread where the bug came up.
In a customer or feedback channel
With your CRM and support tools connected, Claude pulls from account notes, support tickets, and feedback channels at once, and shows the messages and accounts behind every claim.
In a data or metrics channel
With your warehouse connected, Claude writes the query, runs it, and posts the chart with the SQL right there in the thread.
In a docs or policy channel
With your document store connected, Claude reads the current version and answers from it, quoting the section and linking to it.
In your team's working channel
With your ticket or project tracker connected, Claude reads the tracker and the channel discussion together and tells you who's blocked, on what, and for how long.
Learn more
- Best practices for working with Claude Tag(opens in new tab): The how-to: tagging, reviewing results, and habits for the first weeks.
- How Claude Tag works(opens in new tab): The product docs, including memory, identity, and what Claude can access in each place.
- Admin setup guide(opens in new tab): Connecting tools, scoping access per channel, spend controls.
- Security and data handling(opens in new tab): How Claude's access is scoped and what stays in your workspace.
- Help center(opens in new tab): Troubleshooting and account questions.