Loading

Teach Claude your way of working using skills

Learn how Claude Skills let you package proven work approaches so Claude automatically applies them across conversations.

10 minClaude
Loading

What are skills?

Think about the last time you created something with Claude that turned out really well. Maybe it was a presentation, an analysis, or a report. What made it work? Claude brought intelligence and capability, but you also played a crucial part—you explained your standards, you described the structure that works for your needs, you provided examples showing what you wanted, and you caught and fixed things that weren't quite right.

Instead of having to repeat this process the next time you complete a similar task, Skills let you package what you've learned. Then, whenever the context matches, Claude applies the expertise automatically. You're not explaining the same standards repeatedly. You're not hunting for that document with your guidelines. You're not fixing generic output to match what you know works. Claude recognizes the situation, loads your approach, and applies it.

Creating a skill is an act of description. By the time you've built one, you can name the format a task needs, the tone that fits your voice, and an example of what a good result looks like, and hand all three to Claude in one move.

Why skills matter for your work

You have tasks where you've figured out what works—a way of structuring reports, a framework for analysis, a style for client communication. But every time you start a new conversation with Claude, you're explaining it all over again or fixing the output to match your standards.

Skills solve this. Package your approach once, and Claude applies it automatically in any chat.

What you get out of Claude is mostly decided by what you put in. Your format, your standards, and your examples are the most valuable context you can give it, so they're worth writing down once, properly, instead of reconstructing from memory in every chat.

Before skills: You ask Claude to create a quarterly business review. Claude can already build presentations, but making them match your standards means explaining your preferences each time. You could document guidelines in a Project, but they don't automatically apply when you need them.

With skills: After creating a QBR skill, you ask for the same presentation. Just by mentioning a task related to an existing skill’s name or purpose, Claude can recognize it. In this case, Claude will load your QBR skill. In Claude’s thinking you’ll see “Reading QBR skill”. It automatically applies your brand guidelines and preferred structure, generating a deck that matches your standards from the start.

Where Skills fit into how you work with Claude

Projects

You might already use Projects for certain work. Projects make sense when context accumulates over time. Think: a product launch with evolving plans, research that builds on previous findings, a campaign that unfolds over weeks. You can upload documents, build conversation history, and everything stays organized in one workspace. But Projects are bounded, and whatever context you upload to a project only exists there.

Skills work everywhere. Create a Skill once, and it's available in any conversation—regular chats, inside Projects, across all your work with Claude. Skills activate automatically when you reference them, regardless of where you're working.

Use Skills for repeatable procedures you want applied automatically—your brand guidelines, your analysis framework, your report format. Use Projects for work that needs accumulated context—a product launch, a research project, an ongoing campaign. Use both together when your work benefits from persistent context and standardized procedures.

Custom Instructions

You might also use custom instructions. These are preferences about how Claude works with you in general, like "ask clarifying questions before starting" or "keep explanations concise." They apply universally to everything Claude does for you.

Unlike custom instructions, Skills can contain far more detail. They can include extensive instructions, complete reference libraries and detailed frameworks that would otherwise clutter custom instructions.Skills are also specific to certain types of work and activate only when relevant. For example, "When creating financial models, use this validation framework" lives in a skill, as it won’t apply to everything, only financial modeling work.

Regular prompting

When you need Claude to do something once, just prompt well. Explain what you want, provide context, refine the output. This works perfectly for one-off tasks or exploratory work.

Skills work differently. They are active everywhere you work with Claude. This means you’re not re-uploading materials and re-explaining standards. Skills also combine automatically when work requires multiple areas of expertise, coordinating without you specifying each one.

Skills also unlock higher quality outputs that would be difficult to achieve through prompting alone. They can package together complete reference libraries, validation frameworks, quality standards, and proven methodologies. This built-in expertise produces results that otherwise would require extensive explanation and rounds of prompting.

Recognizing when a skill will help your work

Skills range from simple formatting rules to complete workflows that pull data from multiple sources, analyze it, and generate reports. Create a skill when you've figured out how you want a task done and want Claude to follow that approach consistently. This applies in different situations:

You've refined an approach through experience

While working with Claude, you've figured out how something should be done, and find yourself explaining it to Claude multiple times. When you want Claude to follow that refined approach automatically rather than you explaining it fresh each time, that's a good skill opportunity.

  • Weekly team update skill: structures updates with wins, blockers, and priorities in the format that keeps meetings focused
  • Customer feedback analysis skill: categorizes responses, identifies patterns, surfaces priority requests—your framework for making feedback actionable
  • Sales call prep skill: researches accounts, summarizes recent interactions, and generates talking points for effective calls
  • Research synthesis skill: evaluates sources, extracts key findings, identifies contradictions, and organizes by theme

Quality depends on having specific materials

Some work needs specific examples, templates, domain knowledge, or assets to meet your standards. Skills become powerful for packaging everything together so quality is consistent.

  • Brand compliance skill: bundles logo files, color codes, approved fonts, and layout templates for consistent company standards
  • Technical documentation skill: references notation guides, terminology standards, and uses diagram templates for documentation consistency
  • Legal contract skill: checks against standard terms, validates regulatory requirements, applies clause libraries and approval checklists

Setup normally requires assembling multiple pieces

Even occasional work might require gathering multiple files or tools, explaining how they work together, coordinating different requirements. Skills eliminate the setup burden—package everything once and have it available whenever that situation arises.

  • Product launch skill: follows your messaging framework, generate contracts from your templates, creates tasks in project tracker
  • Market analysis skill: combines research frameworks, competitive benchmarks, and regulatory context into evaluations
  • Board presentation skill: pulls financial data, operational metrics, and strategic updates into quarterly reviews

Ready to create a skill?

Skills are available on Free, Pro, Max, Ultra, Team, and Enterprise plans. They also need Code execution and file creation turned on, since Skills run in Claude’s secure sandboxed computing environment. On Free, Pro, Max, and Ultra plans, check that this setting is enabled in Settings > Capabilities. On Team and Enterprise plans, an organization Owner controls both this setting and Skills in Organization settings > Plugins & skills, on the Policy tab.

To get started, open Customize > Skills and add a pre-built skill from Discover. From there, when you describe a task to Claude that references a skill’s name or description, Claude recognizes it and loads the skill automatically.

Learn how to write your own custom skills, incorporating guidance from our skills best practices to understand the principles that make skills most effective.

You also don’t have to be technical to start creating skills. Try creating skills using Claude. Start by identifying a well-suited task and describing it for Claude to turn into a skill. Claude will build and structure it into a properly formatted skill file.

Practice: turn one task into a skill

Pick a task you've explained to Claude more than once. The description you give Claude does most of the work, and three moves carry it:

  • Name the format. "Three sections, wins, blockers, and priorities, each with at most three bullets" hands Claude the exact shape to fill in.
  • Set the tone. Say who the output is for and how it should read, like "direct and factual, written for a manager to skim".
  • Paste one good example. A real output you were happy with tells Claude more about your quality bar than any description of it.

Then describe the skill to Claude in one message, with your own details in place of the team-update ones:

Create a skill for my weekly team update. The format: three sections, wins, blockers, and priorities, each with at most three bullets. The tone: direct and factual, written for my manager to skim. Here's an example of an update that worked well: [paste one you were happy with].

Check that your skill holds up

A skill starts saving you time once you've tested it. Open a new conversation and ask for the task the way you normally would, such as "draft this week's team update from these notes". Two checks tell you whether it worked:

  1. In Claude's thinking, look for "Reading [your skill's name]". If it isn't there, the task you described didn't match your skill's name or description, so adjust one of them, or mention the skill by name, and try again.
  2. Put the result next to the example you pasted into the skill. Same structure? Same register? Anything you'd still fix by hand is a line worth sharpening in the skill itself.

The habit worth keeping goes beyond skills themselves: whenever you hand Claude work that matters, name the format, the tone, and an example of what good looks like. When you catch yourself naming the same three things for the same task twice, that's your cue to package them into a skill.

Additional Resources

Getting started

Going deeper