This tutorial offers a full list of the AI fluency behaviors cited in the Anthropic Education Report: The AI Fluency Index(opens in new tab). It's a quick reference to help you understand what each behavior looks like alongside specific tactics you can try in your day-to-day work.
Loading