Loading

Anthropic Education Report: The AI Fluency Index

Anthropic's AI Fluency Index measures 11 observable behaviors across thousands of Claude.ai conversations to understand how people develop AI collaboration skills.

10 min

Originally published February 23, 2026.

People are integrating AI tools into their daily routines at a pace that would have been difficult to predict even a year ago. But adoption alone doesn't tell us much about the impact of these tools. A further, equally important question is: as AI becomes part of everyday life, are individuals developing the skills to use it well?

Previous Anthropic Education Reports have studied how university students and educators use Claude. We found that students use it to create reports and analyze lab results; educators use it to build lesson materials and automate routine work. But we know that any person who uses AI is likely to improve at what they do. We wanted to explore this further, and to understand how people using AI develop "fluency" with this technology over time.

In this report, we begin answering that question. We track the presence or absence of a taxonomy of behaviors that we take to represent AI fluency across a large sample of anonymized conversations.

In line with our recent Economic Index, we find that the most common expression of AI fluency is augmentative—treating AI as a thought partner, rather than delegating work entirely. In fact, these conversations exhibit more than double the number of AI fluency behaviors than quick, back-and-forth chats.

But we also find that when AI produces artifacts—including apps, code, documents, or interactive tools—users are less likely to question its reasoning (-3.1 percentage points) or identify missing context (-5.2pp). This aligns with related patterns we observed in our recent study on coding skills.

These initial findings present us with a baseline that we can use to study the development of AI fluency over time.

Measuring AI fluency

To quantify AI fluency, we use the 4D AI Fluency Framework, developed by Professors Rick Dakan and Joseph Feller in collaboration with Anthropic. This framework helps us define 24 specific behaviors that we take to exemplify safe and effective human-AI collaboration.

Of these 24 behaviors, 11 (listed in the graph below) are directly observable when humans interact with Claude on Claude.ai or Claude Code. The other 13 (including things like being honest about AI's role in work, or considering the consequences of sharing AI-generated output), happen outside Claude.ai's chat interface, so they're much harder for us to track. These unobservable behaviors are arguably some of the most consequential dimensions of AI fluency, so in future work we plan to use qualitative methods to assess them.

For this study, we focused on the 11 directly observable behaviors. We used our privacy-preserving analysis tool to study 9,830 conversations that included several back-and-forths with Claude on Claude.ai during a 7-day window in January 2026.1 We then measured the presence or absence of the 11 behaviors; each conversation could display evidence of multiple behaviors. We assessed the reliability of our sample by checking whether our results were consistent across each day of the week, and across the different languages in our sample (we found that they were).2 This, finally, gave us the AI Fluency Index: a baseline measurement of how people collaborate with AI today, and a foundation for tracking how those behaviors evolve over time as models change.

Horizontal bar chart titled 'Behavioral indicator prevalence' showing the share of 9,830 Claude.ai conversations that exhibit each of the 11 AI fluency behaviors, ranked from most to least common and color-coded by competency (Description, Delegation, Discernment): iterates and refines 85.7%; clarifies goal before asking for help 51.1%; provides examples of what good looks like 41.1%; specifies format and structure needed 30%; sets interaction mode 30%; communicates tone and style preferences 22.7%; identifies when AI might be missing context 20.3%; defines audience for the output 17.6%; questions when AI reasoning doesn't hold up 15.8%; consults AI on approach before execution 10.1%; checks facts and claims that matter 8.7%.

Prevalence of each AI fluency behavioral indicator across 9,830 Claude.ai conversations, ranked from most to least common and color-coded by competency.

Results

With our first study, we've found two main patterns in Claude use: a strong relationship between AI fluency and iteration and refinement through longer conversations with Claude, and changes in users' fluency behaviors when coding or building other outputs.

Fluency is strongly associated with conversations that exhibit iteration and refinement

One of the strongest patterns in the data is the relationship between iteration and refinement and every other AI fluency behavior. 85.7% of the conversations in our sample exhibited iteration and refinement: building on previous exchanges to refine the user's work, rather than accepting the first response and moving to a new task. These conversations showed substantially higher rates of other fluency behaviors, as the chart below shows:

Grouped bar chart titled 'Iteration and refinement' comparing behavior rates in conversations with iteration versus without iteration: clarifies goal 54.5% vs 30.9% (+23.6pp); provides examples 44.4% vs 21.8% (+22.6pp); identifies missing context 22.8% vs 5.7% (+17.1pp); specifies format 32.4% vs 16.1% (+16.3pp); questions reasoning 17.9% vs 3.2% (+14.7pp).

Behavioral indicator prevalence in conversations where the user iterates and refines (n=8,424) versus conversations without iteration and refinement (n=1,406). All behaviors are substantially more prevalent in conversations with iteration and refinement.

On average, conversations with iteration and refinement exhibit 2.67 additional fluency behaviors—roughly double the non-iterative rate of 1.33. This is especially pronounced for fluency behaviors related to evaluating Claude's outputs. Conversations with iteration and refinement are 5.6x more likely to involve users questioning Claude's reasoning, and 4x more likely to see them identify missing context.

When creating outputs, users become more directive but less evaluative

12.3% of conversations in our sample involved artifacts, including code, documents, interactive tools, and other outputs. In these conversations, people collaborated with AI quite differently.

Specifically, we found substantially higher rates of behaviors that fall within the broader themes of "description" and "delegation." For instance, these conversations are more likely to see users clarify their goal (+14.7pp), specify a format (+14.5pp), provide examples (+13.4pp), and iterate (+9.7pp) compared to non-artifact conversations. In other words, they're doing more to direct AI at the outset of their work.

But this directiveness doesn't correspond with greater levels of evaluation or discernment. In fact, it's the opposite: in conversations where artifacts are created, users are less likely to identify missing context (-5.2pp), check facts (-3.7pp), or question the model's reasoning by asking it to explain its rationale (-3.1pp). Our Economic Index finds that—unsurprisingly—the most complex tasks are where Claude struggles the most, so this seems particularly noteworthy.

Grouped bar chart titled 'The artifact effect' comparing behavior rates in conversations with artifacts versus without artifacts: refines and iterates 94.1% vs 84.5% (+9.7pp); clarifies goal 64% vs 49.3% (+14.7pp); provides examples 52.9% vs 39.5% (+13.4pp); specifies format 42.8% vs 28.3% (+14.5pp); checks facts 5.5% vs 9.2% (-3.7pp); questions reasoning 13% vs 16.2% (-3.1pp); identifies missing context 15.8% vs 21% (-5.2pp).

Behavioral indicator prevalence in conversations with artifacts (n=1,209) versus without artifacts (n=8,621). Description and delegation behaviors increase in artifact conversations, while all three discernment behaviors decrease.

There are several possible explanations for this pattern. It might be that Claude is creating polished, functional-looking outputs, for which it doesn't seem necessary to question things further: if the work looks finished, users might treat it as such. But it's also possible that artifact conversations involve tasks where factual precision matters less than aesthetics or functionality (designing a UI, for instance, versus writing a legal analysis). Or users might be evaluating artifacts through channels we can't observe—running code, testing an app elsewhere, sharing a draft with a colleague—rather than expressing their evaluation within that same initial conversation.

Whatever the explanation, the pattern is worth paying attention to. As AI models become increasingly capable of producing polished-looking outputs, the ability to critically evaluate those outputs, whether in direct conversation or through other means, will become more valuable rather than less.

Developing your own AI fluency

As with all skills, AI fluency is a matter of degree—for most of us, it's possible to develop our techniques much further. Based on the patterns in our data, there are three areas where we've found many users could improve their skills:

Staying in the conversation. Iteration and refinement is the single strongest correlate of all other fluency behaviors in our data. So, when you get an initial response, it's worth treating it as only a starting point: ask follow-up questions, push back on any parts that don't feel right, and refine what you're looking for.

Questioning polished outputs. When AI models produce something that looks good, it's the perfect moment to pause and ask: is this accurate? Is anything missing? Does this reasoning hold up? As we discussed above, our data show that polished outputs coincide with lower rates of critical evaluation, even though users go to greater lengths to direct Claude's work at the outset.

Setting the terms of the collaboration. In only 30% of conversations do users tell Claude how they'd like it to interact with them. Try being explicit by adding instructions like, "Push back if my assumptions are wrong," "Walk me through your reasoning before giving me the answer," or, "Tell me what you're uncertain about." Establishing these expectations up front can change the dynamic of the rest of the conversation.

Limitations

This research comes with important caveats:

  • Sample limitations: Our sample reflects Claude.ai users who engaged in multi-turn conversations during a single week in January 2026. Since we think this is still relatively early on in the diffusion of AI tools, these users likely skew towards early adopters who are already comfortable with AI—i.e., who may not represent the broader population. Our sample should be understood as providing a baseline for this population, not as a universal benchmark. Because the data comes from a single week, it is also unable to capture any seasonal or longitudinal effects. And because it's focused on Claude.ai, we don't capture how users interact with other AI platforms.
  • Partial framework coverage: In this study, we only assessed the 11 of the 24 behavioral indicators that are directly observable in conversations on Claude.ai. All behaviors related to the responsible and ethical use of AI outputs occur outside of these conversations, and are not captured.
  • Binary classification: For each conversation in our sample, we classify each behavior as either present or absent. But this likely misses significant nuance—like arguable or partial demonstrations of behaviors, or overlapping signals between them.
  • Implicit behaviors: Users might demonstrate fluency behaviors mentally (such as fact-checking Claude's claims against their own knowledge) without expressing these behaviors in conversation. This seems especially relevant for our data on artifacts—users might be evaluating Claude's outputs through testing and practical use, rather than through conversation-visible behaviors.
  • Correlational findings: The relationships we identify are correlational. We don't know whether one behavior causes another, or whether they both reflect some common underlying factor, like task complexity or user preferences.

Looking ahead

This study offers us a baseline that we can use to assess how AI fluency is changing over time. As AI capabilities evolve and adoption increases, we're aiming to learn whether users are developing more sophisticated behaviors, which skills are emerging naturally with experience, and which will require more intentional development.

In future work, we plan to extend our analysis in several directions. First, we plan to conduct "cohort analyses," comparing new users to experienced ones in order to understand how familiarity with AI is correlated with fluency development. Second, we plan to use qualitative research methods to assess the behaviors that aren't directly observable in Claude.ai conversations. And third, we aim to explore the causal questions that this work raises—like whether encouraging iterative conversations leads to greater critical evaluation, or whether there are other interventions that could encourage this more effectively.

In addition, we'd like to explore AI fluency behaviors in Claude Code, a platform mostly used by software developers. In preparation for this study, we conducted some initial analysis that found consistency between Claude Code conversations and ones in Claude.ai. But this is still preliminary, and Claude Code's very different user base and functionality implies that more substantial research is necessary.

We expect that the nature of AI fluency will develop and evolve substantially over time. With this and future research, we're aiming to make that development visible, measurable, and actionable.

Bibtex

If you'd like to cite this post, you can use the following Bibtex key:

text
@online{swanson2026aifluency,
author = {Kristen Swanson, Drew Bent, and Zoe Ludwig and Rick Dakan and Joe Feller},
title = {Anthropic Education Report: The AI Fluency Index},
date = {2026-02-16},
year = {2026},
url = {https://www.anthropic.com/news/anthropic-education-report-the-ai-fluency-index},
}

Acknowledgements

Kristen Swanson designed the research, led the analysis, and wrote this report. Zoe Ludwig and Drew Bent contributed to framework alignment, messaging, and review. The 4D Framework for AI Fluency was developed by Rick Dakan and Joe Feller. Zack Lee provided technical support. Hanah Ho helped visualize the data. Keir Bradwell, Rebecca Hiscott, Ryan Donegan and Sarah Pollack provided communications review and guidance.

Footnotes

  1. When researching how people use AI models, protecting user privacy is paramount. For this project, we used our privacy-preserving analysis tool, which enables bottom-up discovery of AI usage patterns by distilling user conversations into high-level usage summaries, such as "troubleshoot code" or "explain economic concepts." For this analysis, we ran 11 separate binary classifiers (one per behavioral indicator) using Claude Sonnet 4 for behavioral classification and Claude Haiku 3.5 for language detection. This means a single conversation could indicate multiple AI fluency behavioral indicators. Conversations were filtered to substantive exchanges with multiple back-and-forths using a screener that excluded greetings, single-word exchanges, test messages, and pure chitchat. Manual review of 200 chats that were screened out indicated that chats of this nature did not qualify for any AI Fluency indicators, so we feel confident that the screener did not influence the relative rankings of AI fluency behaviors observed in the study. No personally identifiable information appears in the analysis.
  2. Behavioral indicators were calculated across a one-week sample (January 20–26, 2026) and held stable day-to-day, with most behaviors varying by only 1–5 percentage points. Saturday rates were slightly lower for some behaviors (e.g., iteration and refinement was 81.4% for Saturday compared to a weekday peak of 87.9%), suggesting modest differences in casual versus purposeful use, but no day showed meaningful structural deviation. Rates were also consistent across six languages (English, French, Spanish, Chinese, Japanese, and German), with most behaviors varying by 3 percentage points or fewer across language groups. Together, these findings suggest that the behavioral patterns captured here reflect consistent habits in how people engage with AI, rather than being artifacts of timing, day of week, or linguistic and cultural context.