Loading

Tokens: why some inputs cost more than others

Claude usage is measured in tokens. Whether you're monitoring a usage bill or wondering when a rate limit will kick in, tokens are the unit of measurement. Learn what a token is, predict how many a piece of text will use, and see how tokens encode meaning.

15 min

You may remember a time when most LLMs couldn't tell you how many r's are in "strawberry." But why does that happen? The answer explains a surprising amount about what language models are good at, what they find hard, and how they use math to produce text. It also explains how your usage is calculated, which impacts how quickly you'll hit a rate limit or what your API bill might look like.

Let's start with some role reversal.

This is a warm-up question, so just take your best guess.

Quick check

If you type "Hello Claude" and hit send, what do you imagine arrives at the model?

Three ways to represent text

Think about this three-character string: "Hi!". Now think about three different ways we could pass that information to a language model.

  1. The exact way you see it. A string: "Hi!".
  2. As a list of characters. ['H', 'i', '!']. The brackets [ ] mean list; this particular list has three items in it.
  3. As one number per character. Every character could correspond to a standard number: 'H' is 72, 'i' is 105, '!' is 33.
string:      "Hi!"
characters:  [ 'H', 'i', '!' ]
numbers:     [ 72,  105, 33  ]

While all three approaches have their uses in code, language models do a fourth, more strategic thing. What arrives is still a list of numbers, but not one number per character from a fixed table: it's one number per chunk of text, from a vocabulary the model learned.

A chunk of text with its numerical ID is called a token.

Tokens

The widget below includes several pieces of text that you can tokenize. Click through the examples, tokenize each one, and see for yourself: how is a token different from a word?

Loading

Over or under?

Now that you know what tokens look like, see if you can predict how many tokens will be produced by tokenizing the following strings.

Loading

Why subwords?

You might be wondering: why not just one token per character, or one per word?

The set of unique token IDs a tokenizer can produce is called its vocabulary. Deciding the just-right token size and vocabulary size is still a matter of some exploration and research, but most public tokenizers aim for a Goldilocks zone. Take a look at the sentence "The tokenizer rocks." chopped up three different ways by three different tokenizers.

With tiny tokens (one per character) the sentence costs 20 tokens. That's going to be slow and expensive to process!

[T] [h] [e] [ ] [t] [o] [k] [e] [n] [i] [z] [e] [r] [ ] [r] [o] [c] [k] [s] [.]

With large tokens (one per word) the sentence only costs 4 tokens, but the model is going to have to learn a huge vocabulary to know niche words like "tokenizer":

[The] [ tokenizer???] [ rocks] [.]

With a middle ground (one token per word or subword) the sentence costs 5 tokens, without the vocabulary having to include as many specialized words:

[The] [ token] [izer] [ rocks] [.]

A tokenizer's vocabulary is baked into the model, and cannot be changed after it is trained. Any specific model is said to be "locked to a tokenizer" because it only ever learned what token 4062 means, not what "quick" means.

Decoding output

So now you know that the text you send to a model becomes a list of token IDs before it's processed. A model's output is also a list of token IDs. Try decoding this reply.

Loading

From tokens to meaning

Tokenization gives every chunk of text a number, but tokens with similar IDs like 9906 and 9907 aren't related - they're just neighbors in a list. A model needs a way to know that cat and kitten are close in meaning, even if their IDs are far apart in the vocabulary. Models do this by assigning each token a multi-dimensional score.

Let's start with a 2D scoring system.

Loading

Embeddings

An LLM embedding works the same way as the scoring you just did. Each word (or really, each token) becomes a point, and similar words (tokens) land near each other. Real embeddings are more complicated in two ways:

  1. An LLM embedding has thousands of dimensions, not just two. You can imagine we could also include an axis for "dangerous" that might help us separate our tiger from our kitten.
  2. The meaning captured in a single dimension isn't labeled, and may actually mean something there isn't even a great human word for. Cuteness is in there somewhere, but there's no axis explicitly named "cuteness" - the model invents or discovers the dimensions during training, and the process of decoding what they mean is one focus of interpretability research.

Examine "cat" in 2, 3, and thousands of dimensions

2 dimensions       "cat" = [ 8.0,  3.5 ]                                cute, big
3 dimensions       "cat" = [ 8.0,  3.5,  1.0 ]                          cute, big, dangerous
4,096 dimensions   "cat" = [ 0.031, -0.184, 0.772, …, -0.094 ]          (no labels)

The exact number of dimensions varies by model. 4,096 is a common size in open-weight models.

Want to explore embeddings further? Ask Claude to build you a visualization:

I'm learning about embeddings. I understand that a token becomes a point in a space with many dimensions, that similar tokens land near each other, and that the dimensions aren't labeled with human words. Help me build intuition by making an interactive visualization: place a couple of dozen everyday words in a small embedding space, let me pick any word and see its nearest neighbours, and let me add a word of my own to see where it lands and why.

Recap

So now you know that the text you send to an LLM becomes a series of tokens, and tokens become embeddings.

text:        "Hi"
token:       [ 13347 ]
embedding:   [ 0.12, -0.48, 0.91, …, 0.07 ]

Congratulations! This is a huge step towards understanding how a language model works.

You may already be intuiting that the information captured in embeddings (how cute and big and everything things are) plays a huge part in how a language model makes sense of its inputs and picks the right outputs. If so, your intuition is correct!

If these four statements feel true, you've got what this lesson set out to teach.

  • You can explain why a 100-character URL costs more tokens than a 100-character sentence.
  • You can predict roughly how many tokens a chunk of text will be.
  • You know why a model is locked to its tokenizer, and why rarer words are chopped into pieces.
  • You can explain what an embedding is and why it matters using the words "score," "dimension," and "nearby."

Next: How context affects Claude's performance and cost · Choosing a Claude model for knowledge workers · choose an effort level in Claude · in Claude Code

Learn more: How AI works · AI capabilities and limitations