Loading

Use Claude Duet to proactively handle your everyday tasks

How to set up and get the most out of Claude Duet (research preview).

9 min

Claude Duet (research preview) is a proactive agent you message the way you’d message a trusted coworker. You can give it anything from a quick request, to a bigger task, to ongoing work it keeps moving while you’re away.

How Claude Duet is different from Claude

Claude Duet and the Claude app are two separate apps, and it’s the same Claude in both. Claude Duet runs on your Claude account, so it has access to the memory, skills, and connectors you’ve already set up in Claude.

You work with Claude Duet differently in a few ways:

  • It comes to you: The Claude app waits for you to open a chat, and you work on something alongside Claude. Claude Duet comes to you. Each morning, it sends you a short brief on the most important items in your email and calendar. Throughout the day, it keeps tabs on your connected apps, and it messages you when something needs your attention.
  • You message it like you would a person: You can message it through typing or voice in one ongoing thread, so a quick reply and a weeklong project both start in the same place, like how you communicate with coworkers.
  • Work continues when you step away: It works on its own computer in the cloud, so it can keep working after you close the app. You’ll receive a notification when something is ready or needs your review.
  • You set the limits: Claude Duet can get things done in the apps you connect. It’s built to check with you before taking important actions, like sending an email or making a purchase, but it won’t always ask first, for example when it runs a task you’ve scheduled. You can turn off a connector’s tools in your connector settings.
Loading

Put its proactivity to work

A proactive agent doesn’t have to wait to be asked to do something. It can keep an eye on your work while you’re away, which enables more ambitious or long-running asks. For instance, consider giving it the whole responsibility where you would have given it a single task.

FromTo
Draft replies to the emails that are waiting on me.Don’t let anyone wait more than two days for a reply from me. Draft the replies and bring them to me to send.
Chase down the latest overdue invoice in my Stripe, and draft the reminder for me to approve.Keep my invoices paid on time. Chase down anything overdue, and bring me the reminders to approve.
Pull together a brief on this company before my 2 pm meeting.Make sure I never walk into a meeting unprepared. The evening before, compile a one-page brief across our emails, shared docs, and past notes.

Claude Duet works from the context in your Claude account and the apps and tools you set up.

1. Set up Claude Duet

If you don’t have access yet, join the waitlist. Once your account has access:

  1. Get the app: Claude Duet is a standalone app for iOS and Android. When it’s your turn, open the invitation email on your phone and follow the setup steps for iPhone or Android. Sign in with the Claude account you already use. On a computer, you can open it on the web at claude.ai.

  2. Connect your tools: Claude Duet can use the apps you’ve already connected in Claude. Start with your email and calendar. Then add the apps where your work is, such as Google Drive, HubSpot, QuickBooks, or Docusign. You can manage access in your Claude settings. It can do more for you once it knows your work, so start by connecting the tools it doesn’t have yet.

  3. Turn on notifications: They let Claude Duet reach you when something is ready or needs you.

  4. Check what Claude Duet knows: Your context is the foundation Claude Duet works from. Once your tools are connected, check that Claude Duet can access the right information and is aligned with your priorities. Ask:

    • “What do you know about me and my work?”
    • “Based on my last few weeks of work, what do you think my priorities are?”

    Correct what’s wrong, or fill in gaps that might help Claude Duet going forward.

    As you work, continue adding your judgment about the work or its proactivity. Claude Duet can save notes about your preferences, so over time it becomes more tuned to you. Along with your preferences, include context or your rationale, so that Claude Duet can judge future cases. For example:

    • “This could have waited until the morning brief. Vendor updates only matter to me when a date or a price changes.”

2. Get something off your plate

Message it like you would a person. Type a message or record a voice message. Ask it for whatever is top of mind, like doing the research for a decision you need to make, or scheduling a meeting. You can have it draft replies while you’re on the go, or remind you of what’s on your to-do list with the first step already done.

If you’re not sure where to begin, try one of these:

  • Start with one small task: Pick something that is already on your list today. A small task lets you see how Claude Duet works in your apps before you give it more.
    • “Clear out anything in my inbox that I don’t need to read.”
    • “Track replies to the invite I sent Tuesday, and add attendees to the event tracker doc.”
  • Give it your whole to-do list: Type it or say it aloud, in any order, in one message. Claude Duet can answer the quick questions right away and turn the rest into tasks.
  • Ask what it could take on: Claude Duet suggests tasks from your own email and calendar, and you choose which to keep.
    • “What could you take on for me this week?”

3. Hand it bigger jobs

You can start a larger task the same way, with a message. Describe what you need, and Claude Duet works out which apps to use and how much effort the job takes. Bigger results come back as files you can review and edit, such as a research brief, a financial model, a slide deck, or a dashboard.

Try it on a task where you would otherwise open several apps and put the answer together yourself:

  • “Find everything I’ve promised people by email and haven’t done. Start the first step of each one, and draft the quick replies for me to approve.”
  • “Build me one page I can check every morning. Is the business healthy, and where should I look?”
  • “Each evening, look at tomorrow’s calendar. For every meeting with someone outside my company, send me a one-page brief from our emails and shared docs.”

If you have something specific in mind, add a line to your message. You can:

  • Tell Claude Duet where to look and which apps to use:
    • “Use last month’s report in my Drive as the template.”
  • Say what kind of result you want back:
    • “Turn what you find into a one-page summary I can forward to my team.”
  • Put recurring work on a schedule:
    • “Do this every Friday afternoon.”

Good to know: Larger tasks, like building a financial model or a deck, require more model turns and background work. They use more of your plan’s limits than a quick request does.

Loading

4. How you will hear back

Claude Duet messages you in your main thread. With notifications on, you also see the message on your phone. It sends a few kinds of messages:

  • A morning brief: Each morning, it looks across your email and calendar, picks what most needs your attention, and can start the first steps, like drafting replies for you to review.
  • Updates on your tasks: Throughout the day, it sends updates on the work it’s doing and follows up on threads that have gone quiet.
  • Something it noticed: Between tasks, it checks your connected apps every few hours and messages you when something needs you.
  • A request for your approval: When Claude Duet checks with you before an important action, like sending an email or making a purchase, it shows you what it’s about to do and waits for your approval. If you can’t approve right away, Claude Duet finishes the rest of the task and brings the approval back to you later.

Good to know: It checks your accounts at set intervals, so something urgent can arrive between checks.

When a message arrives:

  • Read before you approve: Review drafts and approval requests before you confirm them.
  • Check where a number came from: When it gives you a number or a summary, it tells you which email, file, or spreadsheet it came from. Open it to verify.
  • Say what you want more or less of: You can tell it what you want to hear about and how often.
    • “Leave newsletters out of my updates. I only want to hear about email that needs a reply from me.”
    • “Good catch. Whenever a date changes, tell me, and also tell me what else it affects.”
Loading

5. Keeping track of your work

The phone app has tabs at the bottom of the screen, and you can add channels for separate topics.

  • Chat: Your main thread stays in one place, so Claude Duet picks up where you left off.
  • Tasks: The Tasks tab shows what Claude Duet is working on and highlights tasks that need your input. When Claude Duet can see that a task is over, it can close the task for you. If it closes one too soon, you can reopen it.
  • Make: Finished work, like a research brief, a financial model, a slide deck, or a dashboard, appears in the Make tab.
  • Channels: You can also start separate channels for different topics, and they share the same memory. You don’t need channels to get started. Add one when a topic keeps coming up and you want to keep it apart from your main thread. Some people keep one per client or per area of the business, such as sales, staffing, and events.
Loading

Research preview: known limitations

During the research preview, keep these limits in mind:

  • Where it’s available: Whether you can use Claude Duet depends on your plan and your country. The help center lists who can get access.
  • It can get things wrong: It may misread a thread or miscalibrate what’s urgent, and it can miss something that arrives between checks. Read each approval before you tap it.
  • It uses your plan’s limits: Work it does in the background, like the morning brief and check-ins, also counts, so you may reach your limits sooner than with chat alone. The help center explains pricing and usage limits.
  • Projects and connectors: It can’t see all of your projects yet. Some connectors work with limits in Claude Duet or aren’t available yet. See the help center’s list of limitations for which ones.
  • Off-limits actions: It doesn’t make phone calls or send text messages to other people. Some actions are off-limits even with your approval, such as trading securities or accessing someone else’s account.
  • It’s built around work: We built its core functionality around work, so personal errands, such as booking tickets, aren’t quite as strong.

See the help center for more. You can send feedback or report any issues directly from the chat by telling Claude Duet in plain words what happened, and it will pass your report to our team.