This video shows Claude in Cowork. If you don’t see Cowork, start a new conversation in Claude and follow the same steps.
Watch the full workflow in the video, then follow the steps below to set it up yourself.
In the video — Mark, a product lawyer, gets a Slack message from a product manager: does a feature change reopen a review he wrote in January? He has a few minutes and none of the context he had when he wrote the memo. A scheduled task had already sorted his morning; a skill pulls the prior decision; he verifies the source line before he replies.
Step 1: Set up the brief skill
Set up onceEverything in this workflow runs on one skill — /brief. It knows where your past decisions live, how your reviews are structured, and writes back what was concluded with a citation for every claim.
You’ll use it two ways: a daily mode that sorts your morning in step 2, and a topic mode that answers a specific question in step 3. The Legal plugin(opens in new tab) ships with /brief already built. You add the plugin, point it at your sources, and tell Claude to tailor it to your team.
Add the plugin and set it up:
- Open the Legal plugin(opens in new tab) and add it. The plugin comes with the
/briefskill, built on how a working legal team uses it. - Connect the tools(opens in new tab) the skill draws on: your inbox, calendar, task tracker, chat, and wherever your reviews and decisions are stored. The skill reads across all of them.
- In the chat bar, pick a place Claude can read, edit, and save to (a working folder in the desktop app, or a project), so every brief lands somewhere you can find it later.
With the plugin added and your sources connected, tell Claude to tailor /brief to your team — where your decisions live, how your reviews are structured, and the format you read fastest:
Customize the /brief skill from the Legal plugin for my team. Our reviews and past decisions live in [where our reviews are stored] — set up the daily memo and the topic brief around how my reviews are structured and the format I read fastest.
Claude walks you through your document store and templates, then rewrites the skill to match. Claude shows the result as a file card. Select Save plugin to add it to your account. Run it on a question you already know the answer to, check the citations, and tell Claude to fix anything it got wrong.
Step 2: Schedule the morning brief
Set up oncePut the /brief skill from step 1 on a morning schedule, so it runs on its own and you don’t type the same prompt every day. At the time you set in the scheduled task, it reads your inbox, tracker, and chat and leaves one short memo: what’s due today, what’s new, what’s urgent. You open Claude to a sorted list instead of a full inbox to triage.
There are two ways to create it: ask Claude to set up a scheduled task, or open Scheduled in the sidebar and add a new one.
Here’s the prompt to set it up — replace the blanks with your own:
Set up a scheduled task for every [weekday at 8am]: read my [Gmail, issue tracker, and Slack] and run /brief in daily mode to write a memo with what's due today, what's new, and what's urgent.
To use a folder on your computer during a scheduled task, keep your computer on and awake with the Claude desktop app open so Claude can access it.
Step 3: Run a brief on a question
Per questionIn step 2 you put /brief on a schedule for the daily memo. The other way to use it is on demand: when a specific question lands, you run /brief on that one question and get a cited answer back in minutes. In the video, the question is whether a feature change reopens a review from January.
It’s the same skill, so it already knows where your reviews live — your prompt only has to carry the question:
/brief does [the new request] change our conclusion on [the prior review]?
The brief comes back short and organized: what you’d decided before, what’s different now, and where the two don’t line up. Every point links to the exact source it came from, so you can check it yourself — which is the next step.
Step 4: Verify before you sign
Per questionStep 3 gave you the brief: the question answered quickly, with every claim cited back to its source. Before you act on it, read the source behind the finding you’ll rely on. You’re the one signing the reply.
To check the part that matters:
- Find what the question reopens — the brief lists the parts of your prior review it affects.
- Click the citation on the claim you’re relying on — every claim links back to its source section.
- Read the line in the source — check that the brief quoted it correctly.
- Make your call — the answer is yours to sign once you’ve read the source yourself.
Step 5: Reply and close the loop
Per questionOnce you’ve verified the answer, finish the rest of the work — the part that happens in your other tools. Through connectors to your messaging and project-management tools, Claude can:
- Reply to your teammate — with a messaging connector (Gmail, Slack), Claude drafts the response right in the tool you’d send it from.
- Close out the request — with a task-tracker connector (Jira, Linear, Asana), Claude posts your decision, links the source, and marks the ticket done.
In Manual mode, Claude asks before it sends or changes anything, unless the tool is set to Always allow. You can do both in one prompt:
Draft a reply to [the product manager] in [your messaging tool] — my view: [your call on the question]. Then close the ticket in [your task tracker]: post my decision and the brief's list of what the question reopens, link the source review, and mark it done.
Make it yours
This setup isn’t legal-specific and can work for any role that fields fast questions about past decisions:
- Support and escalations — what did we tell this customer last time, and what’s changed since?
- Compliance and risk — which assessments does this change reopen?
- Finance — what assumptions did we approve in the last forecast, and does the new request hold to them?
- Engineering on-call — what did we decide about this system’s failure modes, and does the new alert fit a known one?
The setup is the same every time:
- Get a skill that knows where your decisions are recorded and how you read them — from a plugin you tailor, or one you describe to Claude.
- Schedule it so the day is sorted before you start it.
- Run a brief on the question; verify the source line before you sign.
- Close the loop with a connector so the decision lands where your team can find it.
Learn more
- Introduction to Claude Cowork(opens in new tab). Take the full course to dive deeper into the product.
- Customize Claude(opens in new tab). Learn how to set up connectors, skills, and instructions.
- AI Fluency: Framework and Foundations(opens in new tab). Take the full AI fluency course to work towards effective, efficient, and ethical AI use.
- The 4 Ds of AI Fluency(opens in new tab). Learn practical skills and mental models behind building AI fluency.
- Use Claude Cowork safely(opens in new tab). Understand access, approvals, and what Claude can see.