About a third of conversations with Claude produce a written deliverable, like a document or presentation (Anthropic Economic Index(opens in new tab), June 2026). With Claude Slides, you can ask for a deck in any conversation with Claude. It opens beside the conversation, where you can edit it, present it and download it.
1. Ask for a deck
You can ask for a deck in any conversation with Claude(opens in new tab), on the web, in the desktop app, in the mobile app, or in Claude Code.
Before you ask, think about what Claude should know. The more context it has, the better the deck will be. Say what the deck is for and who will read it, then give Claude:
- Information: Attach your files, such as a memo or your meeting notes, or name the project or connected tool they're in.
- Design: Attach a past deck you like, or name your design system.
You can also start without any files. Paste in rough notes, or use dictation or voice mode(opens in new tab) to talk through what you want to say. Ask Claude for an outline, correct it, then ask for the deck.
Here are a few ways to ask:
- From a document or notes: "Turn the attached strategy memo into a 10-slide deck for Thursday's leadership review. Build it around the memo's recommendations, one slide each, and end on the decisions we need from the room."
- From numbers in a connected tool: "Pull Q3 revenue, new customers and churn for my accounts from our CRM and make a quarterly review deck for regional leadership. Keep it to one chart per slide."
- From a deck you already have: "Use last quarter's board update (attached) as the pattern and rebuild it with the Q3 numbers in this spreadsheet. Flag any slide where the story changed direction."
You can also open Artifacts in the sidebar and start a deck under Make something new, then describe it in the conversation that opens.
2. What to expect while Claude builds
When you give Claude a lot of information, it may get straight to work. When your request is shorter, it may ask a few questions first, or share a short outline for you to respond to.
If a fact or figure isn't in your material, Claude is designed to ask you for it, or to leave a visible placeholder on the slide and mention it in its reply.
Always review Claude's work and check the details. Look at the places where Claude made an assumption, and check figures against your source material before you present. To learn more about evaluating Claude's output, read How people check Claude's work(opens in new tab), our education report.
In this example, Claude shares its plan before it builds, then leaves a placeholder for a figure it didn't have:
3. Keep it on brand
Claude can build your deck in your brand's fonts and colors when you have a design system set up in Claude. What to do depends on what you have:
- You have a design system: Claude uses your own default if you've set one. Otherwise it uses your organization's, unless you've turned that off for yourself. If there's no default at all, it asks which design system to use. To use a different one for this deck, choose it in the message box under + > Design system before you send the request.
- Your design system is in standalone Claude Design (claude.ai/design): it has to be migrated first. One person can migrate every design system in your organization from the Artifacts page. See Migrate from standalone Claude Design(opens in new tab).
- You don't have one yet: attach a deck or brand file and ask Claude to match its look. To start every future deck on brand, see Setting up a design system in Claude(opens in new tab).
4. Change the deck
You can change the deck yourself, leave a comment for Claude, or ask in the conversation. Changes save as you make them, so there's no Save button.
By hand
Edit a slide the way you would in PowerPoint or Keynote: click to select, double-click text to retype it, and drag to move or resize. Use the toolbar to add text, images, tables and shapes. Properties shows the settings for what you selected, such as font and color.
Use the slide thumbnails to add, reorder or duplicate slides. Skip slide leaves a slide out when you present or download, without deleting it.
With a comment
Use a comment to change one part of a slide. Turn on comments, click the chart or text you want changed, and write your request. Keep Send to Claude checked and post it. Claude makes the change and replies in the comment thread. You need edit access to the deck to send a comment to Claude.
By asking
To change several slides, their order, or the look of the whole deck, ask in the conversation beside the deck. Say which slides you mean, by number or title, and Claude is designed to change only those. For example:
- "Slide 4 is a wall of text. Turn it into a chart and one takeaway line."
- "Cut this to a five-slide version for the executive summary, and move the risks slide ahead of the timeline."
5. Add charts and images
Charts: tell Claude what data to show, or name the file or connected tool it's in, and Claude draws the chart on the slide. The chart shows the data from when Claude built it. If the numbers change, ask Claude to update it.
Images: attach the logos, product shots and photos you want to use, or drop them onto a slide yourself. Claude may not be able to find or create photos for you.
6. Add notes and present
Claude can write speaker notes for you. Ask for them as a script to read from, and you can keep less text on the slides. You can also type your own under each slide. Notes never appear on the slide itself.
Present plays the deck full screen from inside Claude. Once the deck has notes, Present with speaker notes opens a second window with your notes, a clock, and the current and next slides.
7. Share it or download it
Other people can't open your deck until you share it. With Share, you choose who can open it and whether they can view, comment or edit. People you invite need a Claude account. On Team and Enterprise plans, an owner of your organization decides whether you can share outside it. For the options on each plan, see Share artifacts(opens in new tab) in the Help Center.
Teammates with edit access can work in the deck at the same time as you, and the slide thumbnails show who is on each slide.
For someone who can't open the link, download the deck and send the file. With Download, you can save it as:
- Web page (.html), which plays in a browser like Present does and keeps the slide transitions
- Current slide as an image (.png)
- PowerPoint, current fonts
- PowerPoint, basic fonts, which replaces your fonts with ones every computer has
In PowerPoint, you can keep editing text boxes, tables, pictures, slide backgrounds and speaker notes. Charts, icons and shapes become pictures. Slide transitions and skipped slides are left out.
If you've connected Google Drive(opens in new tab), you can also send the deck to Google Slides. Open Share, choose Export, and pick Google Slides under Send to. You get an editable copy in your Google Drive.
If your deck is already a PowerPoint file, Claude can work inside PowerPoint itself. See Building a PowerPoint with Claude(opens in new tab).
If something looks off
| What you see | What to do |
|---|---|
| The deck is generic and misses your points | Claude had little to work from. Give it your notes, the source file or the earlier conversation, and ask again. |
| You wanted a deck you can edit in Claude and got a PowerPoint file | Ask Claude: "Make this a Slides deck." If that doesn't work, check that you can start a deck under Artifacts > Make something new. |
| You wanted a PowerPoint file and got a deck in Claude | Ask for "a .pptx" by name, or open the deck and use Download. |
| Slides isn't offered anywhere | On Team and Enterprise plans, an owner turns it on(opens in new tab) under Organization settings > Artifacts. |
| The deck doesn't look like your brand | Check which design system is selected in the message box under + > Design system. |
More resources
- Using Claude for prototypes and UX(opens in new tab) for screens, flows, and clickable prototypes.
- Setting up a design system in Claude(opens in new tab) so every deck starts on brand.
- Collaborate with your team in Claude artifacts(opens in new tab) for how decks, docs, and designs are shared and edited.
- Building a PowerPoint with Claude(opens in new tab) when your deck is already a PowerPoint file.
- Visit the Help Center(opens in new tab) for more support and troubleshooting.