A feature idea is easier to judge when people can click through it. With Claude Design, you describe the feature in a conversation and Claude builds a prototype your team can open and try. If Claude has your design system, it builds the prototype from your own components, like your product's real buttons and forms.
1. Start a design
You can start a design from wherever you work with Claude.
- In any conversation: ask for a prototype, a mockup or a set of screens, on the web or in the desktop app.
- From the sidebar: open Artifacts, choose Design under Make something new, and describe what you want in the conversation that opens.
- In Claude Code, inside your repository: ask the same way. There, Claude can also read your product's code, as section 3 explains.
The design opens beside the conversation on a canvas you can pan and zoom. Each screen sits on its own artboard. The design is saved under Artifacts, and other people can't open it until you share it.
2. Prototype the feature
Here are some kinds of prototypes you can ask for, with prompts to try.
A new feature
Describe the screen, its sections and how they behave.
- "Design a new settings page for our SaaS app with sections for account, billing, notifications, and integrations. Include a sidebar nav and make each section expandable."
- "Prototype a search experience with filters, faceted results, and a detail panel that slides in from the right when you click a result. Make it clickable."
- "Build an approval workflow UI where managers can review, comment on, and approve or reject submitted requests in a queue."
Alternatives for a design review
Ask for each approach on its own artboard. You and your reviewers can then compare them side by side.
- "Show me three different layouts for a user profile page: one card-based, one with a left sidebar, and one with top tab navigation. Put each on its own artboard."
- "Create two versions of this checkout flow on separate artboards, one single-page and one multi-step, so I can compare them in a design review."
A whole flow
Describe the journey step by step.
"Map out the flow for a user who wants to upgrade from a free plan to a paid plan. Start from the dashboard where they see the upgrade prompt, through the plan comparison page, payment form, confirmation, and the updated dashboard with premium features unlocked."
Internal tools and admin panels
Claude Design works well for internal tools, like admin panels and moderation queues. People can click through the prototype and see whether the steps work before the screens are polished.
"Design an admin panel for managing user accounts: a searchable table with filters for plan type and status, and a detail drawer that shows account history and lets you modify permissions."
Claude may not have every fact, such as your real pricing. It may ask you, or make an assumption. Always review Claude's work and check the details before you share the design. To learn more about evaluating Claude's output, read How people check Claude's work(opens in new tab), our education report.
3. Build with your own components
Claude can build a prototype with your real components, the same buttons and forms your product already uses. The prototype then matches what engineers will build. Without your components, Claude draws its own version that only looks similar.
You can get a prototype that matches your product in either of these ways:
- Set up a design system (recommended): a design system keeps your colors, type and components in one place in Claude. Once your organization has set a default, Claude uses it for any design your team starts. Each teammate can set their own default instead, or turn the organization's off for themselves. See Setting up a design system in Claude(opens in new tab).
- Work from Claude Code in the repository: ask for the design from a Claude Code session inside your project. Claude can read the code and pick up the colors, type and spacing your product already uses. This needs no setup.
Whichever you choose, these habits help:
- Name components in your prompts: "use the ProductCard component" or "follow the same layout as the settings page" tells Claude which ones to use.
- Point Claude at the interface code: in a large repository, tell Claude which package or folder holds the components.
- To change a component, ask Claude: your real components appear on the artboard exactly as they are in your code.
- Refresh after the library changes: a design system synced from your code keeps a copy of your components from the last sync. Sync it again after a release.
4. Refine on the artboards
You can change a design yourself, leave a comment for Claude, or ask in the conversation. Changes save as you make them, so there's no Save button.
- By hand: click an element to select it, double-click text to retype it, and drag to move it. Use the toolbar to add text, notes, shapes and new artboards. Properties shows the settings for the element you selected.
- With a comment: to change one element, turn on comments, click the element, write what you want, and keep Send to Claude checked. Claude makes the change and replies in the comment thread.
- By asking: for a larger change, such as a new state or another alternative, ask in the conversation.
For example: "Show how this page handles the empty state, the error state and a loading state. Put each on its own artboard next to the current one."
5. Review it with your team
With Share, you choose who can open the design and whether they can view, comment or edit. People you invite need a Claude account. For the options on each plan, see Share artifacts(opens in new tab) in the Help Center.
What each person can do depends on the access you give them:
- Can view: they open the design, click any element to read its size, spacing and colors, and run a clickable artboard with Play. They can't change anything.
- Can comment: the same, plus comments on the elements they click.
- Can edit: they change the design themselves and add notes on the canvas. People in your organization who can edit can also send a comment to Claude as a request.
People with edit access can work on the canvas at the same time, and you see each other's changes as they happen.
On Team and Enterprise plans, an owner of your organization decides whether you can share outside it. For someone who can't open the link, use Export. You can export:
- One artboard as a PNG, PDF or HTML (.zip) file
- The whole prototype as one web page (HTML), from Share > Export
- Every artboard in one PDF
6. Continue in Claude Code
Claude Code can open a prototype made in Claude Design. An engineer can then build from the actual artboards and the components in them, not from a screenshot.
- If you designed in Claude Code: stay in the same session and ask Claude to build it. To come back later, open the design from Artifacts and use the button next to Share to reopen the session that made it.
- If you designed somewhere else: give the engineer edit access to the design. In Claude Code, inside the repository, they paste the design's link and ask Claude to implement it.
Before you start the build
A few steps make the design easier to build from:
- Name artboards and components clearly: Claude Code reads those names in the design.
- Write down decisions as you make them: if you chose tabs over a sidebar, say why in a note on the artboard, where Claude Code can read it.
- Ask for the empty, error and loading states first: also ask how the screen behaves with very little data and with far more than you expect.
7. An example from idea to implementation
- A PM describes the feature in a conversation. It is a notification center with filtering and bulk actions.
- Claude builds a first prototype from the organization's design system, and a designer refines it on the artboards.
- The PM shares the design for an async review, and the team plays the prototype and comments.
- An engineer opens the design in Claude Code and asks Claude to implement it.
If something looks off
| What you see | What to do |
|---|---|
| You asked for a deck and got artboards with no Present button | Decks are a separate kind of artifact, Claude Slides. Ask for slides or a deck, and Claude can turn a design into one in the same conversation. See Making slides and presentations with Claude(opens in new tab). |
| The prototype doesn't respond to clicks | Press Play above the artboard. If the artboard has no Play button, ask Claude to make it clickable. |
| The screens don't use your real components | Claude doesn't have them yet. See section 3. |
| Claude Design isn't offered anywhere | On Team and Enterprise plans, an owner turns it on(opens in new tab) under Organization settings > Artifacts. |
| A design system you made at claude.ai/design isn't in the + > Design system menu | It has to be migrated first, from the Artifacts page. See Migrate from standalone Claude Design(opens in new tab). |
| Someone can't open the link you shared | On Team and Enterprise plans, an owner of your organization decides whether you can share outside it. Use Export to send them a file instead. See who can open a shared artifact(opens in new tab). |
More resources
- Making slides and presentations with Claude(opens in new tab) for decks.
- Setting up a design system in Claude(opens in new tab) so designs use your components and type.
- Collaborate with your team in Claude artifacts(opens in new tab) for how designs are shared and edited with your team.
- Visit the Help Center(opens in new tab) for more support and troubleshooting.