Loading

Using Claude for your small business

Walk through three workflows from the Small Business plugin — plan payroll, close the month, get a Monday brief — and what Claude does at each step.

15 minClaude
Loading

This video shows Claude in Cowork. If you don't see Cowork, start a new conversation in Claude and follow the same steps.

Running a small business means working across a lot of tools — your books, your payments, your CRM, your inbox. The answers you need usually live across all of them.

With the Claude for Small Business plugin installed and set up in Claude, a short prompt can help run a multi-step workflow for your business.

Below are three examples: what each prompt runs, what Claude does at each step, and what you have when it's done.

Get a pulse on your business

Help me build a Monday morning brief every week in Slack. Pull my cash position from QuickBooks, incoming settlements from PayPal, pipeline movement from HubSpot, and what's on my calendar this week. Tell me the three things that need my attention today.

Small Business

This prompt starts the /monday-brief skill, which gives Claude instructions for reading every connected business tool and writing a single page you can scan in a minute. After customizing the plugin, Claude leads with what matters most for your business.

1
Claude reads every connected tool
Accounting for cash and receivables, payment processor for sales trend, CRM for pipeline, calendar for the week, email for anything urgent.
2
Claude writes a section per connected tool
With one tool you get one section; each tool you add fills in another. The skill notes which tools it read from so you can verify any number at its source.
3
Claude ranks what most needs you
A short list of things to act on first, with the reason each one made the list.
Outcome
A one-page brief, ready every Monday morning if you put it on a schedule.

Close the month with fewer errors

Close out March for me. Reconcile my QuickBooks transactions against PayPal settlements, flag anything that doesn't match, and write the P&L narrative as a document I can send straight to my accountant.

Small Business

This prompt starts the /close-month skill, which gives Claude instructions for reconciling your books, flagging anything that doesn't line up, and writing a close packet for your accountant. After customizing the plugin, Claude follows your category conventions and the flags you care about.

1
Claude reconciles accounting against payments
Compares what each system recorded, matches by amount and date, and lists what doesn't line up — missed settlements, missed deposits, fee mismatches.
2
Claude flags what needs a second look
Uncategorized transactions, likely duplicates, expenses without a receipt.
→
You sort the flags
Tell Claude what each one is — “the Coastline charge is packaging, cost of goods” — and it updates the spreadsheet.
3
Claude writes the close packet
A reconciliation spreadsheet with every transaction matched or flagged, plus a one-page plain-English summary you can forward to your accountant.
Outcome
The close packet, ready for your accountant to work from. Claude prepares the reconciliation; the call on what to change in your books stays with you and your accountant.

Plan payroll with confidence

Get me ready for payroll on the 15th. Pull my cash position from QuickBooks, my incoming PayPal settlements, and any overdue invoices. Show me whether the next 30 days covers payroll, then draft a reminder for each overdue customer matched to how they've paid before. Show me the drafts before anything sends.

Small Business

This prompt starts the /plan-payroll skill, which gives Claude instructions for forecasting the next 30 days of cash and drafting reminders for overdue invoices. After customizing the plugin, Claude knows your team and how each customer pays.

1
Claude reads cash and builds the forecast
Reads your bank balance, open invoices, bills due, and incoming settlements, and builds a 30-day cash view with the low point and payroll dates marked.
→
You review the forecast and decide whether to chase
Chase what's overdue, or skip ahead to the next payroll.
2
Claude ranks overdue and drafts the reminders
Reads each overdue invoice, scores the customer on how they've paid before, and drafts a reminder calibrated to that history — friendly for someone who pays on time, firmer for a repeat late payer.
→
You read each draft, change what you want, and approve
Tell Claude which reminders to send.
Outcome
A 30-day cash chart, a ranked overdue list with payment history, a reminder for each one ready to send, and a clear read on whether payroll is covered.

Things to note

  • Choose how Claude checks with you. The plugin's skills tell Claude to get your approval before it sends, posts, or pays. Your permission settings and what you allow each tool to do also decide when Claude has to stop and ask. Some settings let it go ahead without asking, and one of them may be your default. For anything that involves money or customers, check both, set Claude to ask you first, and read each action before you approve it.
  • The big decisions stay with you — Claude prepares the work and shows you what it found, but the calls that matter — what to charge, what to sign, what to send your accountant — are yours and your professionals' to make.
  • The skills update when you correct them — tell /invoice-chase you chase at 15 days, or tell /monday-brief what to lead with, and ask Claude to add the change to the plugin. Save the plugin again when Claude shows the updated version, and the next run uses the change. The pattern is in How to customize plugins in Claude.
  • Your existing permissions hold — Claude reads what your account in each tool can read. It can't see data you don't already have access to.
  • How Anthropic uses your data depends on your plan. Read the policy for individual plans or for Team and Enterprise plans.

Learn more