Loading

Using Databricks for Data Analysis

Integrate Claude with Databricks to access organizational data through Unity Catalog using custom functions, vector search, and natural language queries.

15 minClaude

The Databricks integration provides Claude with access to your organization's internal data through Unity Catalog, enabling analysis of your databases, running custom business logic, and accessing unstructured documents.

Reminder on Databricks Components

Before exploring what Claude can do with Databricks, it's important to understand three core components that exist within your Databricks workspace:

  1. Unity Catalog Functions: Custom Python or SQL functions your organization has created for specific calculations, data transformations, or API integrations. These might include proprietary scoring algorithms, normalized financial calculations, or business-specific data processing logic.

  2. AI Search (formerly Vector Search): Semantic search indexes built on your organization's documents and datasets. These allow searching conceptually similar content even when exact keywords don't match.

  3. Genie: A natural language interface that translates plain English questions into SQL queries against your data. Genie uses metadata about your tables and columns to understand business terminology and generate appropriate queries.

What This Connector Provides

Integration Capabilities

Through the Databricks integration, Claude can access resources in your workspace:

  • Execute Custom Functions: Claude can run Unity Catalog functions defined by your organization. This includes executing complex business logic, applying calculations, or calling external APIs through functions your team has created. For example, if your organization has built a custom customer health score function, Claude can apply it consistently across analyses.

  • Semantic Search: Using AI Search indexes, Claude can find relevant documents and content based on meaning rather than just keywords. This is particularly useful for searching through contracts, research reports, customer feedback, or technical documentation where similar concepts might be expressed in different ways.

  • Natural Language Queries: Through Genie, Claude can translate plain English questions into SQL queries. Instead of writing complex SQL, you can ask questions like "What was our revenue growth last quarter?" and Claude will use Genie to generate and execute the appropriate query.

  • Governed Access: When you sign in with your own Databricks account, Claude can only access data and execute functions that your account has permission to use in Unity Catalog.

How Claude Uses Databricks Data

Claude applies Databricks capabilities in several ways to support comprehensive data analysis:

  • Multi-Source Analysis: Claude combines results from database queries, vector searches, and custom functions to provide comprehensive insights. For example, when validating an investment thesis, Claude might query historical financial performance from your portfolio database, search through past due diligence reports for similar sector investments, and apply your proprietary IRR calculation function to model expected returns.

  • Iterative Exploration: Claude can query data, analyze initial results, and refine searches based on findings. This allows for analysis where insights from one query inform the next.

  • Custom Logic Application: By executing Unity Catalog functions, Claude applies your organization's specific rules and calculations. This ensures that proprietary metrics, adjusted calculations, and company-specific logic are applied uniformly across all analyses.

  • Contextual Query Building: When you ask questions in plain English, Claude uses Genie to translate them into appropriate SQL queries. This translation considers your table structures, column names, and relationships to generate accurate queries that match your database structure.

  • Pattern Recognition: Through AI Search, Claude can find patterns and similarities across documents and data. This helps in finding related issues, similar transactions, or comparable situations that might not be obvious through traditional keyword searches.

Setting up the Databricks Connector

This guide uses three Databricks servers, each added as a separate connector:

  1. Functions Server: Accesses Unity Catalog functions for calculations, business logic, and data transformations.

  2. AI Search Server: Enables semantic search across indexed documents and datasets.

  3. Genie Agent Server: Provides natural language to SQL query translation for one Genie Agent (formerly Genie Space).

Databricks also offers a Databricks Genie connector in the connectors directory. It connects Claude to Databricks's Genie One MCP server, which answers questions across your workspace, and is separate from the Genie Agent server in this guide.

Technical details of the Databricks connectors can be found in Databricks's MCP Server Documentation. Authentication with the Databricks connectors is handled via OAuth (for Claude.ai and Claude Desktop).

Adding the Connector as an Organization Owner

Before you start, ask a Databricks workspace admin to turn on Managed MCP Servers on the workspace Previews page. If your workspace restricts incoming IP addresses, the admin also needs to allow Claude's.

  1. Navigate to Organization settings > Connectors.

  2. Click “Add” (or “Add connector”) and choose the custom option. If you then see “Web” and “Desktop,” select “Web.”

  3. Enter integration URL for your Databricks workspace

  4. Name the integration. Remember that each Databricks server is added separately, so consider naming each uniquely (e.g., "Databricks UC", "Databricks Genie Agent", "Databricks Search")

  5. Follow any prompts to finish. If asked how people sign in, see Get started with custom connectors using remote MCP.

For Individual Users

After an owner adds the connectors, connect each one from your connectors. Learn about finding and connecting tools.

Common Use Cases

Available Resources Example

To illustrate how these capabilities work together, consider a private equity firm with the following Databricks resources configured:

Tables in this scenario

  1. portfolio_companies: Company details, acquisition information, current valuations, and debt levels

  2. financial_statements: Period financials including revenue, EBITDA with adjustments, and operational metrics like customer count and churn

  3. market_comparables: Sector comparable companies with valuation multiples and growth rates

  4. due_diligence_docs: Repository of due diligence reports, analysis documents, and deal memos

Unity Catalog Functions in this scenario

  1. calculate_normalized_ebitda(): Applies standard private equity adjustments to reported EBITDA, removing one-time costs and normalizing owner compensation

  2. compute_portfolio_irr(): Calculates internal rate of return and money-on-invested-capital based on cash flows and holding periods

  3. estimate_debt_capacity(): Models maximum leverage capacity with covenant compliance stress testing under various scenarios

Vector Search Index in this scenario

  1. due_diligence_index: Semantic search across all due diligence documents, deal memos, and analysis reports

Portfolio Exit Readiness Analysis

Example input prompt:

Which portfolio companies are ready for exit? Show valuation ranges and expected returns based on current market multiples.

For this analysis, Claude might use the different UC Functions and Genie in the following steps:

  1. Genie: Identify portfolio companies held >3 years and retrieve their latest financials.

  2. UC Function: Call calculate_normalized_ebitda() for each company to apply PE adjustments.

  3. UC Function: Execute compute_portfolio_irr() to calculate IRR and MOIC for each company.

  4. Genie: Query market comparables and apply sector multiples to normalized EBITDA for valuation ranges.

Claude might then report its results in a summary showing exit-ready companies with IRR, MOIC, and valuation ranges based on current market multiples.

New Deal Valuation

Example input prompt:

We're evaluating TechCorp acquisition (SaaS, $45M revenue, $12M EBITDA). What's a fair valuation and how much debt can we support? Include previous due diligence records in your analysis.

To complete this request, Claude might follow this workflow:

  1. Genie: Query market comparables for similar-sized companies in target's sector to establish valuation benchmarks.

  2. UC Function: Call estimate_debt_capacity() with target metrics to model leverage scenarios and stress-test covenant compliance.

  3. AI Search: Search due diligence index for relevant value creation playbooks and precedent transactions.

  4. Synthesis: Combine results to generate valuation range, recommended capital structure, and relevant precedents.

Ideally, Claude would then respond with a report on the valuation range and a recommended offer price, while citing sources that lead to its recommendation.

Covenant Breach Risk Assessment

Example input prompt:

If we see a 15-25% EBITDA decline across the portfolio, which companies risk covenant breaches? What actions should we take?

For this task, Claude might use the following resources:

  1. Genie: Identify portfolio companies with debt, focusing on those with leverage >4x.

  2. UC Function: Call calculate_normalized_ebitda() for each high-leverage company to establish baseline.

  3. UC Function: Run estimate_debt_capacity() with 15%, 20%, and 25% decline scenarios for each company.

  4. Genie: Query historical financials to identify companies with deteriorating working capital trends.

Claude might then respond with a breach risk analysis, organized by company and scenario.

Tips for Using Databricks

  • Be specific about what data you are looking for.

    • Example: Instead of "Analyze customers", try "Show me our top 20 customers by…"
  • Use "find similar" language for pattern matching

    • Example: "Find feedback that mentions issues like this complaint."
  • Remember that when you sign in with your own Databricks account, Claude can only access the data that you can access.

  • Custom functions provide consistent calculations. Consider adding UC Functions for calculating standardized metrics.

  • Complex analyses may require multiple steps. Ask for a plan first and review Claude's proposed approach.