Loading

Using the 10x Genomics Extension in Claude

Set up and use the 10x Genomics integration with Claude for single cell and spatial genomics analysis through conversational workflows.

3 minClaude

The 10x Genomics integration transforms single cell and spatial analysis into a simple, conversational workflow. Biologists can easily analyze their own sequencing data, while core labs can quickly perform batch processing. This article explains how to set up and use the 10x Genomics integration with Claude to advance your analysis workflows.

The 10x Genomics integration is available as a desktop extension in the Claude Desktop App (download here), and it relies upon Claude's ability to use local connectors via a desktop extension.

What this integration provides

The 10x Genomics integration enables researchers to create and manage single cell genomics analysis workflows in conversation with Claude. Users can upload data, configure and launch Cell Ranger pipelines, monitor analysis status, and download results using natural language prompts instead of command-line tools or web interfaces. The integration translates conversational requests into actions on the 10x Cloud Analysis platform, streamlining workflows for gene expression, cell multiplexing, and CRISPR screening analyses.

Who should use the 10x Genomics integration

  • Computational Biologists: Researchers who analyze single cell genomics data and want to streamline cloud-based analysis workflows

  • Bioinformaticians: Scientists who process multiple samples and need efficient batch processing capabilities

  • Research Scientists: Lab researchers who generate single cell data and want an intuitive interface for running standard pipelines

  • Core Facility Managers: Staff who process samples for multiple research groups and need to manage numerous analyses

Who can access the 10x Genomics integration

Any user with a 10x Cloud Analysis account (create a free account here)

More details on accessing the integration can be found in the 10x Genomics MCP Server Documentation.

Setting up the 10x Genomics integration

The 10x Genomics integration is available as a desktop extension in the Claude Desktop App (download here). For Organization Owners (Team and Enterprise), setting up the integration involves making the extension available to your organization. For individual users, setting up the integration involves installing the extension from inside the Claude Desktop App.

For Organization Owners (Team and Enterprise)

If your organization uses the Desktop Extension Allowlist (i.e., restricts which Desktop Extensions users can access)…

  1. Navigate to Admin settings > Connectors
  2. Click “Desktop” tab at the top
  3. Confirm that “Allowlist” it toggled on
  4. Click the “Browse” button
  5. In the search field, type “10x Genomics”
  6. Click on 10x Genomics
  7. Click “Add to your team”
  8. Instruct your team to download the Claude Desktop App to access the integration by following the instructions below for Individual Claude Users

If your organization does not use the Desktop Extension Allowlist (i.e., does not restrict which Desktop Extensions users can access)…

  1. Navigate to Admin settings > Connectors
  2. Click “Desktop” tab at the top
  3. Confirm that “Allowlist” it toggled off
  4. If the Allowlist is toggled off, all users in your organization will already be able to access the Desktop Extension directory using the instructions below for Individual Claude Users

For Individual Claude Users

  1. Download the Claude Desktop App
  2. In the Claude Desktop App, navigate to Settings > Extensions
  3. Click “Browse extensions”
  4. Click “10x Genomics”
  5. Click “Install”
  6. Follow the instructions to authenticate with your 10x Cloud Analysis account

Learn about installing desktop extensions from the directory.

Common use cases

  • Set up a Cell Ranger count analysis

  • Set up a Cell Ranger multi analysis with multiplexing

  • Batch process multiple samples

  • Monitor and download analysis results

  • Interpret QC metrics and results

Sample prompts and prompting best practices can be found in the 10x Genomics MCP Server Documentation.

More resources from 10x Genomics