Loading

Using the Benchling connector in Claude

Set up and use the Benchling integration with Claude to connect to Benchling R&D platform data for experiments, notebooks, and structured records.

10 minClaude.ai

The Benchling integration connects Claude to Benchling R&D platform data, enabling scientists to ask questions and receive clear summaries with links back to source experiments, notebooks, and structured records—all while maintaining existing access permissions. This article explains how to set up and use the Benchling integration with Claude to advance your R&D workflows.

The Benchling integration relies upon Claude's ability to use remote connectors.

What this integration provides

When Claude sends a query to Benchling, it can search across the full breadth of a customer’s Benchling environment. This covers experimental results and study data, notebook content such as text and attachments, and structured records like registry items, inventory, and templates. The Benchling integration brings these different data types together to provide a unified answer, saving scientists from having to manually piece information across entries or projects. You can also choose to pull in public literature sources, combining internal and external knowledge in one place. All results follow the same access permissions already set in Benchling, ensuring people only see the data they are meant to.

Who should use the Benchling integration

  • Bench Scientists & Research Associates - want to quickly find and summarize the right data, whether from Benchling or external sources, and use it to decide on next steps in their experiments.
  • Team Leads & Project Managers - need concise summaries of ongoing work and alignment with external findings to guide project planning.
  • Computational Biologists & Informatics Teams - want to ask governance questions and assemble curated datasets from Benchling that can be used for deeper analysis or shared across teams.
  • Program Leads - need automatically generated reports that combine Benchling study results with external context or public data, giving them a clear view of progress and next steps.
  • R&D Leaders & Executives - require portfolio-level insights to spot trends across programs and benchmark against public industry data.

Who can access the Benchling integration

Benchling customers who meet the following criteria:

  • Benchling AI (Deep Research) enabled in your tenant
  • API access (V3 APIs, including AI Agents endpoint)
  • Benchling remote MCP enabled for your tenant

No additional setup is required beyond connecting Claude to the Benchling connector and authenticating with your Benchling login credentials.

More details on accessing the integration can be found in Benchling’s MCP Server Documentation.

Setting up the Benchling integration

For Organization Owners (Team and Enterprise)

  1. Navigate to Admin settings > Connectors
  2. Click "Browse connectors"
  3. Click “Benchling”
  4. Click “Add to your team”
  5. Get a Server URL from Benchling by clicking the link provided
  6. Paste the Server URL into field provided
  7. Click “Continue”

For Individual Claude Users

  1. Navigate to Settings > Connectors
  2. Click “Connect”
  3. Follow the instructions to authenticate with your Benchling account

Learn about finding and connecting tools in Claude.

Technical details of the Benchling integration can be found in Benchling’s MCP Server Documentation.

Example use cases

Cross-Source Comparison:

Compare the IC50 results from my last two Benchling experiments with recent PubMed articles on AAV stability.

Insight Summarization:

Summarize the key findings from Benchling experiments and highlight how they align with external literature trends.

Recommendations:

Based on our last three in vivo results in Benchling and recent FDA guidance, what should we test next?

Portfolio Insights:

Aggregate results from our top five Benchling programs and highlight which ones are showing the strongest early efficacy signals compared with industry benchmarks.