Loading

Using the Benevity connector in Claude

Connect Claude to Benevity's database of nonprofits to discover and research charitable organizations.

9 minClaude

The Benevity connector gives Claude access to a database of nonprofit organizations. Search by cause, location, or keyword, and get detailed profiles including mission statements, program descriptions, and geographic focus.

The Benevity integration relies on Claude's ability to use remote connectors.

What this connector provides

  • Access to Benevity's database of verified nonprofit organizations
  • Detailed profiles including mission statements, program descriptions, and geographic focus
  • Keyword search for local and international organizations
  • Direct website links to organizations

Who can use this

Available to all paid Claude plan users (Pro, Max, Ultra, Team, or Enterprise). No Benevity account or authentication is required.

Setting up the connector

For organization owners (Team and Enterprise)

  1. Navigate to Admin settings > Connectors
  2. Select Browse connectors
  3. Find and select Benevity
  4. Select Add to your team

For individual users

  1. Navigate to Settings > Connectors
  2. Select Browse connectors
  3. Find and select Benevity
  4. Follow the instructions to enable

Example use cases

Interest-based discovery:

Find nonprofits working on ocean conservation in the Pacific Northwest

Local charity research:

What community organizations serve homeless populations in Denver?

Pre-donation research:

Tell me about the mission and programs of [organization name]

Corporate giving:

Find verified nonprofits focused on STEM education for workplace giving programs

Frequently asked questions

Does it cost extra?

No. The integration is free for all paid Claude plans. No separate Benevity account is needed.

Can I donate through Claude?

The connector supports research only. To donate, visit the nonprofit's website directly.

How current is the data?

Claude accesses Benevity's database in real time. Organization profiles are updated regularly.

Does it include international organizations?

Yes. The database includes nonprofit organizations worldwide.