The BioRender integration searches BioRender’s scientific template library, finds your own BioRender files, and drafts new figures from a description. This article explains how to set up and use the BioRender integration with Claude to accelerate scientific content creation.
The BioRender integration relies upon Claude's ability to use remote connectors(opens in new tab).
What this integration provides
This integration allows you to search BioRender’s library of scientific templates to quickly find content for your presentations, posters, grant proposal figures, journal graphical abstracts and more. You can also find your own and shared BioRender files, and draft a new figure from a description, a sketch, or a template.
This integration provides access to BioRender’s scientific templates, which include:
- Professionally designed figure templates for meetings, presentations, research posters, grant applications, publications, patient material, internal workflows, etc.
- Regularly updated visual assets curated by world class medical illustrators
Who can access the BioRender integration
- The BioRender integration is available to all BioRender users with an active account.
- Users must log in using their BioRender credentials to authenticate the connection.
- Once connected, they can search BioRender’s templates and their own files directly.
- Searching is free on all BioRender plans. Drafting a figure counts toward your BioRender AI usage.
- Some workplaces need an admin to turn BioRender on first.
- No additional licensing or set up fees are required to access the BioRender integration
More details on accessing the integration can be found in BioRender’s MCP Server Documentation(opens in new tab).
Setting up the BioRender integration
For Organization Owners (Team and Enterprise)
- Navigate to Organization settings > Connectors(opens in new tab)
- Use the Add button to browse all available connectors, then find BioRender and add it for your team
For Individual Claude Users
- Open BioRender in the connectors directory(opens in new tab)
- Connect it to Claude
- Follow the instructions to authenticate with your BioRender account
Learn about finding and connecting tools(opens in new tab) in Claude.
For Claude Code Users
- Connect BioRender in Claude by following the steps above
- Sign in to Claude Code with the same Claude account (run
/loginto switch accounts), then restart Claude Code - Run
/mcpand check that the connector appears in the claude.ai section of the list (if it isn't shown, select Show unused connectors at the end of that section)
Learn about using connectors from Claude in Claude Code(opens in new tab).
Technical details of the BioRender integration can be found in BioRender’s MCP Server Documentation(opens in new tab).
Common use cases
- Grant proposal figures - describe your research or experimental design and get relevant template and icon suggestions to create clear proposal figures for reviewers
I'm working on a figure for a grant proposal about chimeric CAR T cell therapy targeting solid tumors. I need two panels: 1. T cells engineered with chimeric antigen receptors 2. CAR T cells mediate cancer cell death. Can you help me find templates that show CAR T cells receptors and CAR T cells trafficking and targeting cancer cells?
- Journal figures & graphical abstracts - use the text of your paper’s key findings to get template and icon suggestions for creating publication visuals
I need to create a graphical abstract about CRISPR-Cas9 gene editing in plant cells. I want to show the Cas9 protein, guide RNA, DNA double-strand break, and the DNA repair process. Can you find me templates for CRISPR mechanisms and plant cell structures?
- Presentations for conferences & internal lab meetings - describe your experimental workflow or steps to get icon and template recommendations for use in internal lab teams meetings and for creating presentations and posters for use at conferences
I need to explain the experimental workflow for protein crystallization during a presentation. Can you find templates showing the process, including protein expression and purification, protein crystallization, and X-ray diffraction?