Loading

Using the bioRxiv and medRxiv Connector in Claude

Set up and use the bioRxiv integration with Claude to search, retrieve, and summarize preprints from the bioRxiv and medRxiv preprint servers.

15 minClaude.ai

The bioRxiv connector gives Claude access to bioRxiv and medRxiv preprint servers, enabling researchers to search, retrieve, and summarize preprints. This article explains how to set up and use the bioRxiv integration with Claude to track emerging research before peer review publication.

The bioRxiv integration relies upon Claude's ability to use remote connectors.

What this integration provides

This connector gives Claude direct access to bioRxiv and medRxiv, the leading preprint servers for biological and health sciences operated by openRxiv. bioRxiv focuses on basic research across more than 25 life science disciplines, while medRxiv specializes in clinical and health research. These platforms enable scientists to share unpublished manuscripts rapidly, with bioRxiv now hosting over 310,000 preprints. The connector provides early access to cutting-edge research months before traditional peer-reviewed publication.

The connector provides nine primary tool calls that access different aspects of the preprint ecosystem.

  • search_preprints enables users to discover preprints by date range, subject category (neuroscience, genomics, immunology, etc.), or recent submissions, returning DOIs, titles, authors, abstracts, and categories for each result.
  • get_preprint retrieves comprehensive metadata for specific preprints including full abstracts, corresponding author contact information, funding details, license information, PDF URLs, and whether the preprint has been published in a peer-reviewed journal.
  • get_categories lists all 27 bioRxiv subject categories for filtering searches across disciplines from animal behavior to systems biology.
  • search_published_articles tracks preprints that have successfully transitioned to peer-reviewed publication, returning both the original preprint DOI and the published journal DOI with publication dates for analyzing preprint-to-publication timelines.
  • search_biorxiv_publications provides simplified tracking of bioRxiv-specific publication outcomes (excludes medRxiv).
  • search_publisher_articles filters published preprints by specific journals or publishers using DOI prefixes, enabling competitive analysis of which journals publish from the preprint pool.
  • search_by_funder discovers research funded by specific organizations using ROR IDs (e.g., NIH, NSF, European Commission), essential for tracking grant-funded research output.
  • get_content_statistics and get_usage_statistics provide platform-wide metrics on submission volumes, cumulative growth, abstract views, full-text views, and PDF downloads over time.

On the provider side, the connector queries the official bioRxiv/medRxiv RESTful API, accessing metadata stored in their PostgreSQL database. All preprints undergo basic screening for plagiarism and non-scientific content but are NOT peer-reviewed. Preprints receive DOIs for citability and version control tracks revisions over time.

Who should use the bioRxiv integration

  • Academic Researchers: Monitor emerging research in their field before formal publication, identify collaboration opportunities, track competitor labs' preprints, and stay current with fast-moving areas where preprints provide 3-12 month publication lead time.
  • Grant Reviewers & Funding Officers: Track research outputs from funded grants using ROR-based funder searches, assess productivity of research programs, and monitor which preprints from funded work achieve peer-reviewed publication.
  • Journal Editors & Publishers: Discover high-quality preprints for solicitation, analyze which preprints attract reader attention through usage statistics, and understand publication patterns across therapeutic areas or disciplines.
  • Pharmaceutical & Biotech Scientists: Monitor early-stage research relevant to drug targets, track academic publications before patent filings become public, identify emerging therapeutic modalities, and discover potential academic collaboration partners.
  • Science Journalists & Communicators: Find breaking research stories, verify preprint status before reporting, track which preprints generate public interest through download metrics, and identify high-impact studies transitioning to peer-review.
  • Meta-Researchers & Bibliometricians: Analyze preprint-to-publication rates, study time-to-publication across disciplines, investigate funder impacts on research dissemination, and track platform growth trends in open science.
  • PhD Students & Postdocs: Stay current with latest methodologies before publication, find recent work for literature reviews, identify active research groups in their area, and discover which labs are productively publishing in their field.

Setting up the bioRxiv integration

For Organization Owners (Team and Enterprise)

  1. Navigate to Admin settings > Connectors
  2. Click "Browse connectors"
  3. Click “bioRxiv”
  4. Click “Add to your team”

For Individual Claude Users

  1. Navigate to Settings > Connectors
  2. Find “bioRxiv”
  3. Click “Connect”

Learn about finding and connecting tools in Claude.

For Claude Code Users

  1. Command: /plugin marketplace add anthropics/life-sciences
  2. Command: /plugin install biorxiv@life-sciences
  3. Restart Claude Code
  4. Verify that the server is connected with /mcp

Example use cases

Literature Monitoring & Early Research Discovery

  • Scenario: Staying current with rapidly evolving research areas before formal publication
  • Sample Prompts:

Find all neuroscience preprints posted in the last 30 days related to Alzheimer's disease

Search medRxiv for recent COVID-19 clinical trial preprints from the past week

Show me the latest CRISPR gene editing preprints in the molecular biology category

What are the most recent cancer immunotherapy preprints on bioRxiv?

Publication Tracking & Impact Analysis

  • Scenario: Analyzing which preprints successfully transition to peer-reviewed journals
  • Sample Prompts:

Which bioRxiv preprints have been published in Nature journals in the past 6 months?

Track preprints that were published in high-impact journals with DOI prefix 10.1126 (Science)

Show me recent genomics preprints that have been formally published and compare preprint vs publication dates

Find preprints from 2024 that successfully made it into peer-reviewed journals

Funding Agency Research Output Monitoring

  • Scenario: Tracking research productivity and outputs from specific funding organizations
  • Sample Prompts:

Find all preprints funded by the NIH (ROR ID: 021nxhr62) in the past year

What research has the European Commission (ROR: 02mhbdp94) funded that's been posted as preprints?

Show me bioRxiv preprints funded by the Wellcome Trust and track their publication outcomes

Analyze preprint submission trends and usage statistics for platform growth over time