Loading

Using the Blackbaud connector in Claude

Connect Claude to Raiser's Edge NXT to access donor records, gift history, events, and draft personalized communications.

10 minClaude

The Blackbaud connector gives Claude secure access to your Raiser's Edge NXT fundraising data. Look up donor profiles, review gift history, search events, and draft personalized communications through natural language.

The Blackbaud integration relies on Claude's ability to use remote connectors.

What this connector provides

  • Constituent profiles: Access detailed donor records including contact information, affiliations, and giving history
  • Constituent search: Search donors by full or partial name across your database
  • Event discovery: Search fundraising events by name or keyword and retrieve details like dates, locations, and funds raised
  • Gift records: View donation amounts, dates, donors, and associated campaigns
  • Communications: Draft personalized thank-you notes and donor outreach referencing specific gifts
  • Real-time data: Fetch current information directly from Raiser's Edge NXT

Setting up the connector

For Blackbaud marketplace admins

  1. Navigate to the Claude for Blackbaud app in the Blackbaud Marketplace
  2. Connect to your Blackbaud environment
  3. Approve scopes for constituent and event data access

For organization owners

  1. Open the connectors directory
  2. Search for Blackbaud and open its page
  3. Select Connect for your team or Add for your team
  4. Follow any prompts to finish

For individual users

  1. Log in to Claude with your enterprise account
  2. Open the connectors directory
  3. Search for Blackbaud, open its page, and connect it to Claude
  4. Sign in with your Blackbaud ID and grant permissions
  5. The connector shows as "Connected" when complete

Common use cases

Donor lookup

Show me the profile for Jane Smith, including her contact information and recent donations.

When to use: Preparing for donor meetings, reviewing relationships, verifying contact details.

Gift history analysis

What are the details of John Doe's donations over the past year? Include amounts, dates, and campaigns.

When to use: Reviewing engagement, preparing acknowledgments, analyzing patterns. Works well with 1–3 year timeframes.

Event research

Find any events titled 'Annual Gala' and show details including attendance and funds raised.

When to use: Planning future events, comparing performance, researching past activities.

Thank-you letter drafting

Draft a personalized thank-you email to Sarah Johnson for her recent $500 donation to the Building Fund campaign.

When to use: Following up on donations, acknowledging major gifts. Claude retrieves donor info and gift details for personalized communications.

Find all constituents named Williams in our database.

When to use: Locating donors with partial names, finding family members.

Tips for using the connector

  • Use full donor names for accurate constituent lookups
  • Specify time periods in gift history requests
  • Ask naturally, as if asking a colleague
  • Combine multiple requests when helpful
  • Review AI-generated communications before sending, especially with sensitive donor data
  • Claude only accesses data your Blackbaud account authorizes