Loading

Using the Blender Connector in Claude

Connect Claude to Blender so it can read and work with your open scene directly.

10 minClaude

What this connector provides

The Blender connector gives Claude access to your open Blender scene through Blender's Python API. With it connected, you can ask Claude to read and explain a complex node or modifier setup, batch-apply changes across many objects, clean out unused data, and write Python that adds new tools to Blender's interface.

The connector was built by the Blender developers and released as part of Claude for Creative Work.

Setting up the Blender connector

First, add the Blender connector in Claude Desktop, then install an add-on inside Blender so the two can communicate. After setting up once, start the connection from inside Blender each time you work.

Prerequisites

Step 1: Add the connector in Claude Desktop

In Claude Desktop, browse connectors, search for Blender, and add it.

Blender connector page in the Claude Desktop Directory, with an Install button and a note that an add-on is required.

Step 2: Install the add-on in Blender

  1. Open the Blender MCP Server page in a browser alongside Blender.
  2. Drag the install link from that page into the Blender window. Blender will prompt you to add the lab extension repository; allow it.
  3. Drag the same link into Blender a second time. This installs the add-on. Blender will notify you in the status bar when updates are available.

Step 3: Start the connection

  1. Open your Blender project.
  2. Go to Edit > Preferences > Add-ons
  3. Find BlenderMCP tab and enable/ click 'start MCP server'

For more on installing connectors from the directory, see Browsing the Connectors Directory.

The connector is built on the open Model Context Protocol and works with other MCP clients, including Claude Code. For setup outside Claude Desktop, see Blender's MCP server documentation and the Claude Code MCP guide.

Example use cases

Clean up scene naming

Your scene has objects, collections, and materials with default or misleading names left over from earlier iterations.

Look at the open scene and rename the data blocks so each name matches what it contains. Flag any names that are misleading, like a collection called "rocks" that only contains pebble meshes.

Understand a complex setup you didn't build

You've opened a .blend file from the community and want to understand how its Geometry Nodes tree works before you change anything.

Walk through the Geometry Nodes modifier on the active object. Explain what each node group does in the order data flows through them, and write your notes as frame labels inside the node editor so the explanation is saved in the file.

Find what's using an object or material

You want to change or delete something but aren't sure what else in the file depends on it.

List everything in this file that uses the "Glass_Tinted" material, including objects, node groups, and Geometry Nodes setups. Tell me what would break if I removed it.

Find the heaviest objects in a scene

Render times are long and you want to know where the polygon budget is going relative to what's visible on screen.

For each mesh in the scene, report its polygon count alongside how large it appears in the active camera's final render. Sort by polygon count and flag anything that's heavy but small on screen.

Claude Desktop prompt to delete objects whose names start with "Curve" and bounds meshes, except "vol_", and 87 were deleted.

Frequently asked questions

  • Does the connector work on claude.ai in the browser? — No. The connector needs Blender running on the same machine as Claude, so it requires Claude Desktop.
  • Does Claude edit my .blend file directly? — Claude operates on the open scene through Blender's Python API. Changes apply to your session and are written to disk when you save in Blender.
  • Do I need to know Python? — No. You describe what you want and Claude writes and runs the Python. You can ask to see the code first if you want to review it or learn from it.