Loading

Using the Candid connector in Claude

Connect Claude to Candid's database of 1.9M+ nonprofits and foundations for organizational research, grant discovery, and sector analysis.

10 minClaude.ai

The Candid connector gives Claude access to comprehensive nonprofit and philanthropic data, including 1.9M+ nonprofits and foundations, expert knowledge resources, and the Philanthropy Classification System taxonomy.

The Candid integration relies on Claude's ability to use remote connectors.

Note: This connector is currently in beta with core functionality available.

What this connector provides

  • Search organizations: Find nonprofits and foundations by name, mission, location, work area, transparency seal, or leadership demographics (women, BIPOC, LGBTQ+, people with disabilities)
  • Find mentioned organizations: Automatically identifies organization names in conversation and links them to official Candid profiles
  • Knowledge search: Access Candid's expert knowledge base including research reports, training materials, blog posts, and curated daily news
  • Find relevant taxonomic terms: Uses AI to identify relevant terms from Candid's Philanthropy Classification System based on your descriptions

Who can use this

Available to all paid Claude plan users. Basic search requires no separate Candid account, though some advanced features may require additional authentication.

Setting up the connector

For organization owners (Team and Enterprise)

  1. Navigate to Admin settings > Connectors
  2. Select Browse connectors
  3. Search and select Candid
  4. Select Add to your team

For individual users

  1. Navigate to Settings > Connectors
  2. Select Browse connectors
  3. Search and select Candid
  4. Follow the instructions to enable

Example use cases

Finding local organizations

Find foundations in California that fund youth education programs.

Claude searches with location and subject filters, returning matching foundations with Candid profile links, mission focus, and transparency seal details.

What are the latest trends in climate philanthropy?

Claude searches Candid's knowledge base for recent articles and research, links mentioned organizations, and synthesizes findings.

Finding by mission and criteria

Find nonprofits working on food access in Seattle that are highly transparent.

Claude identifies the geographic area, relevant taxonomy terms, and filters by location, subject, and transparency seals.

Learning resources

I'm new to grant writing. What are best practices?

Claude searches Candid's learning and help sources for expert guidance, training materials, and relevant articles.

Tips for best results

Be specific with locations

  • ✓ nonprofits in Brooklyn, New York
  • ✓ foundations serving rural Montana communities
  • ✗ organizations in the Northeast (too broad)

Describe work, not just keywords

  • ✓ organizations helping homeless youth find permanent housing
  • ✓ funders supporting immigrant and refugee integration programs

Combine multiple filters

  • Environmental organizations in California with BIPOC leadership
  • Healthcare nonprofits in Texas with Platinum transparency seals

Ask follow-up questions

  • Tell me more about [organization name]
  • Are there similar organizations in other states?

Understanding seals of transparency

  • Platinum: Most comprehensive information including impact metrics
  • Gold: Detailed financials and demographics
  • Silver: Program information and organizational details
  • Bronze: Basic core organization information

Frequently asked questions

Does it cost extra?

Basic search is free for all paid Claude plans. Advanced features may require additional authentication.

How current is the data?

Organization data is updated regularly from IRS filings, official registrations, and direct input. The knowledge base and news feed are updated continuously.

Does it include international organizations?

Candid has the most comprehensive coverage of US organizations, particularly IRS-registered 501(c)(3) organizations and US grantmaking foundations.

Can't find a specific organization?

Try searching by EIN, alternate names or acronyms, or broadening your search terms. Coverage is strongest for US-registered nonprofits.

Privacy and data usage

  • The connector accesses publicly available nonprofit information only
  • No personal user data is shared with Candid
  • Search queries are used only to retrieve relevant results

For Candid-specific questions, email partnerships@candid.org.