Loading

Using the ChEMBL Connector in Claude

Set up and use the ChEMBL integration with Claude to access bioactive compound data, biological targets, and activity measurements for drug discovery.

15 minClaude

The ChEMBL connector gives Claude access to EMBL-EBI's ChEMBL database, a manually curated repository of bioactive molecules with drug-like properties, their biological targets, and quantitative activity measurements. This article explains how to set up and use the ChEMBL integration with Claude to accelerate drug discovery through bioactive compound data.

The ChEMBL integration relies upon Claude's ability to use remote connectors.

What this integration provides

This integration connects Claude to the most recent version of ChEMBL, Europe's leading open-access drug discovery database maintained by the European Bioinformatics Institute (EMBL-EBI). ChEMBL contains over 2 million bioactive compounds, 15+ million activity measurements, and data from 76,000+ scientific publications, making it an essential resource for computational drug discovery, target identification, and pharmaceutical research.

This connector provides six primary tool calls that access different facets of the ChEMBL database.

  • compound_search enables users to find molecules by name, ChEMBL ID, or chemical structure (SMILES), returning comprehensive data including molecular properties, synonyms, approval status, and ATC classifications.
  • target_search queries biological targets (proteins, enzymes, receptors) by name, gene symbol, or organism, providing protein accessions, Gene Ontology annotations, and cross-references to UniProt and other databases.
  • get_bioactivity retrieves quantitative activity measurements (IC50, EC50, Ki, Kd values) for compound-target interactions, including assay descriptions, pChEMBL scores, confidence ratings, and literature references from peer-reviewed journals.
  • get_mechanism accesses manually curated mechanism of action data for approved drugs, detailing how compounds interact with their biological targets (e.g., "Cyclooxygenase inhibitor") with action types (INHIBITOR, AGONIST, ANTAGONIST) and supporting references.
  • drug_search finds approved drugs and clinical candidates by therapeutic indication using MeSH disease terminology, returning drugs with their development phase, approval dates, and safety warnings.
  • get_admet provides calculated molecular properties critical for drug-likeness assessment, including lipophilicity (ALogP), polar surface area, hydrogen bond donors/acceptors, Rule of Five violations, and QED drug-likeness scores.

On the provider side, the connector queries ChEMBL's RESTful API and SQL database containing standardized, manually curated data extracted from medicinal chemistry literature, clinical trials databases, and high-throughput screening campaigns. All bioactivity data includes confidence scores, data validity flags, and full provenance tracing back to original publications.

Who should use the ChEMBL integration

  • Medicinal Chemists: Design and optimize lead compounds by analyzing structure-activity relationships (SAR), checking molecular properties against drug-likeness criteria, and identifying structural analogs with improved potency or selectivity.
  • Pharmacologists: Research drug mechanisms of action, identify polypharmacology risks, discover off-target effects, and validate therapeutic targets by examining bioactivity profiles across protein families.
  • Computational Biologists & Cheminformaticians: Build machine learning models for activity prediction, perform virtual screening campaigns, train QSAR models, and conduct large-scale data mining across chemical space.
  • Drug Discovery Scientists: Identify validated drug targets, find chemical starting points for hit-to-lead optimization, benchmark competitor compounds, and assess freedom-to-operate by analyzing approved drugs in therapeutic areas.
  • Academic Researchers: Investigate drug repurposing opportunities, study evolutionary relationships between drug targets, analyze clinical development success rates, and validate findings against established bioactivity data.
  • Pharmaceutical Project Teams: Conduct competitive intelligence on drug pipelines, analyze endpoints for clinical trial design, assess target tractability, and evaluate ADMET liabilities early in development.

Setting up the ChEMBL integration

For Organization Owners (Team and Enterprise)

  1. Navigate to Admin settings > Connectors
  2. Click "Browse connectors"
  3. Click “ChEMBL”
  4. Click “Add to your team”

For Individual Claude Users

  1. Navigate to Settings > Connectors
  2. Find “ChEMBL”
  3. Click “Connect”

Learn about finding and connecting tools in Claude.

For Claude Code Users

  1. Connect ChEMBL in Claude by following the steps above
  2. Sign in to Claude Code with the same Claude account (run /login to switch accounts), then restart Claude Code
  3. Run /mcp and check that the connector appears in the claude.ai section of the list (if it isn't shown, select Show unused connectors at the end of that section)

Learn about using connectors from Claude in Claude Code.

Example use cases

Target-Based Drug Discovery

  • Scenario: Identifying validated compounds for a therapeutic target of interest
  • Sample Prompts:

Find all approved kinase inhibitors that target EGFR with IC50 less than 100 nM

What compounds have been tested against the BCL2 protein? Show me the most potent ones with their bioactivity data

Search for GPCR agonists targeting the adenosine A2A receptor and show their mechanism of action

Compound Optimization & SAR Analysis

  • Scenario: Improving lead compound properties by studying structure-activity relationships
  • Sample Prompts:

Find structural analogs of imatinib with similarity > 85% and compare their target selectivity profiles

What are the ADMET properties for aspirin? Does it pass Lipinski's Rule of Five?

Show me compounds similar to this SMILES structure: CC(=O)Oc1ccccc1C(=O)O, and compare their bioactivity against cyclooxygenase

Competitive Intelligence & Drug Repurposing

  • Scenario: Analyzing therapeutic landscapes and identifying repositioning opportunities
  • Sample Prompts:

What are all the approved drugs for treating hypertension? Show their mechanisms of action

Find the mechanism of action for pembrolizumab and identify all other compounds targeting the same protein

Search for approved oncology drugs that also show bioactivity against inflammatory disease targets