Loading

Using the ClinicalTrials.gov Connector in Claude

Set up and use the ClinicalTrials.gov integration with Claude to search the NIH/NLM registry of 500,000+ clinical trials, analyze endpoints, and support research operations.

15 minClaude

The ClinicalTrials.gov connector gives Claude access to the NIH/NLM registry of 500,000+ clinical studies to search trials, analyze endpoints, and support research operations. This article explains how to set up and use the ClinicalTrials.gov integration with Claude to power clinical, regulatory, and patient-supporting workflows.

The ClinicalTrials.gov integration relies upon Claude's ability to use remote connectors.

What this integration provides

The ClinicalTrials.gov connector gives Claude access to ClinicalTrials.gov API v2, the world's largest clinical trial registry managed by the National Library of Medicine (NLM) at the National Institutes of Health (NIH). With more than 1,200 studies, the database has grown to over 500,000 registered trials across 221 countries and territories, representing the most comprehensive source of clinical research information worldwide.

This connector provides six primary tool calls that access different dimensions of clinical trial data.

  • search_trials is the primary discovery tool, enabling users to find trials by condition (e.g., "diabetes", "lung cancer"), intervention (drug/treatment names), location (city, state, country), sponsor, recruitment status (RECRUITING, COMPLETED, etc.), and development phase (PHASE1-PHASE4), with support for Boolean operators and medical synonym expansion.
  • get_trial_details retrieves comprehensive protocol information for specific trials using their NCT identifier, returning full eligibility criteria (inclusion/exclusion), detailed study design and methodology, primary and secondary endpoints with measurement timeframes, all study locations with contact information, sponsor details, enrollment targets, and links to published results.
  • search_by_sponsor enables pharmaceutical pipeline analysis by finding all trials funded by specific companies or institutions (e.g., "Pfizer", "NIH", "Mayo Clinic"), supporting competitive intelligence and drug development tracking with filtering by condition and phase.
  • search_investigators identifies principal investigators and research sites conducting trials in specific therapeutic areas, returning investigator names, roles, institutional affiliations, facility locations, and associated trial information for site selection and investigator verification.
  • analyze_endpoints systematically compares outcome measures across trials, operating in two modes: single-trial analysis (returns all endpoints for one NCT ID) or aggregate analysis (identifies common endpoint patterns across multiple trials in a therapeutic area), essential for protocol design benchmarking and understanding standard measures in a disease area.
  • search_by_eligibility enables clinical research coordinators to screen for trials matching specific demographic and clinical criteria (age, sex) with support for eligibility keyword searches in inclusion/exclusion criteria text (e.g., "BRCA mutation", "HbA1c > 8%", "ECOG 0-1").

On the provider side, the connector queries ClinicalTrials.gov's RESTful API v2, which accesses a PostgreSQL database updated daily with trial registration data submitted by study sponsors. All interventional trials of FDA-regulated products must be registered before enrollment begins (per FDAAA 801), and results must be submitted within one year of study completion. The database includes structured data fields for conditions (using MeSH terminology), interventions, locations, eligibility criteria, outcome measures, and study design parameters.

Who should use the ClinicalTrials.gov integration

  • Clinical Research Coordinators & Study Recruiters: Screen institutional patient populations for trial eligibility using demographic and clinical criteria, identify nearby recruiting studies for referral programs, verify detailed trial requirements and visit schedules, and coordinate with study sponsors to accelerate enrollment.
  • Pharmaceutical & Biotech Companies: Conduct competitive intelligence on competitor pipelines, analyze clinical development strategies across therapeutic areas, identify partnership opportunities with active research sites, and benchmark study designs and endpoints against industry standards.
  • Principal Investigators & Site Coordinators: Identify collaborating investigators at other institutions, understand which sites are most active in specific disease areas, verify investigator qualifications and track record, and discover trials for potential site participation.
  • Protocol Writers & Clinical Operations Teams: Benchmark endpoint selection by analyzing outcome measures used in similar trials, design eligibility criteria based on prior study standards, identify common recruitment challenges in a therapeutic area, and estimate feasible enrollment timelines.
  • Regulatory Affairs Professionals: Track clinical development programs for regulatory submissions, verify trial registration compliance for FDA-regulated products, analyze phase progression rates and development timelines, and identify precedent trials for regulatory strategy.
  • Clinical Trial Recruiters & Research Navigators: Screen institutional patient populations for trial eligibility, identify appropriate trials for referral programs, coordinate with study sponsors for patient enrollment, and maintain databases of active trials at their healthcare system.
  • Medical Affairs & Health Economists: Analyze trial completion rates and time-to-results, identify gaps in clinical evidence for specific indications, track real-world evidence studies and post-marketing trials, and support payer value dossiers with clinical trial data.

Setting up the ClinicalTrials.gov integration

For Organization Owners (Team and Enterprise)

  1. Navigate to Admin settings > Connectors
  2. Click "Browse connectors"
  3. Click “ClinicalTrials.gov”
  4. Click “Add to your team”

For Individual Claude Users

  1. Navigate to Settings > Connectors
  2. Find “ClinicalTrials.gov”
  3. Click “Connect”

Learn about finding and connecting tools in Claude.

For Claude Code Users

  1. Connect ClinicalTrials.gov in Claude by following the steps above
  2. Sign in to Claude Code with the same Claude account (run /login to switch accounts), then restart Claude Code
  3. Run /mcp and check that the connector appears in the claude.ai section of the list (if it isn't shown, select Show unused connectors at the end of that section)

Learn about using connectors from Claude in Claude Code.

Technical details of the ClinicalTrials.gov integration can be found in the ClinicalTrials.gov MCP Server Documentation.

Example use cases

Clinical Trial Recruitment & Eligibility Screening

  • Scenario: Research coordinators and recruitment professionals identifying eligible trial candidates from their institutional patient populations
  • Sample Prompts:

Find recruiting Phase 3 diabetes trials with HbA1c eligibility criteria between 7-10% for our Boston research site

What breast cancer trials are accepting BRCA-positive candidates at academic medical centers in California?

Search for Alzheimer's trials with MMSE score requirements that match our memory clinic population

Identify pediatric leukemia trials recruiting at major children's hospitals for our referral network

Competitive Intelligence & Pipeline Analysis

  • Scenario: Analyzing pharmaceutical company development programs and therapeutic landscapes
  • Sample Prompts:

What Phase 3 oncology trials is Pfizer currently running? Show their cancer pipeline

Find all GLP-1 agonist trials for obesity. Who are the main sponsors and what endpoints are they measuring?

Show me Moderna's active clinical trials and their development phases

What companies are developing drugs for Parkinson's disease? Analyze their trial endpoints

Systematic Protocol Design & Endpoint Benchmarking

  • Scenario: Designing new trial protocols based on industry standards and precedent studies
  • Sample Prompts:

What are the most common primary endpoints used in Phase 3 diabetes trials?

Analyze endpoints for completed heart failure trials - what timeframes do they use?

Find principal investigators at academic medical centers conducting immunotherapy trials

What eligibility criteria do Phase 2 NASH trials typically use? Show me HbA1c cutoffs

Learn more at How to use the Clinical Trial Protocol skill with Claude