Loading

Using the CMS Coverage Connector in Claude

Set up and use the CMS Coverage integration with Claude to search Medicare Part B coverage policies, NCDs, LCDs, and billing articles instantly.

15 minClaude

The CMS Coverage connector gives Claude access to the CMS Medicare Coverage Database, enabling searches and retrieval of National Coverage Determinations (NCDs), Local Coverage Determinations (LCDs), billing articles, and coverage policy updates for Medicare Part B services. This article explains how to set up and use the CMS Coverage integration with Claude to search Medicare Part B coverage policies instantly.

The CMS Coverage integration relies upon Claude's ability to use remote connectors.

This server may return data governed by third-party license agreements, including those available here. By connecting to this server, you understand and agree to abide by any applicable agreements.

What this integration provides

This integration connects to the CMS Coverage API v1, providing comprehensive access to the Medicare Coverage Database maintained by the Centers for Medicare & Medicaid Services. This connector enables users to search, retrieve, and monitor Medicare Part B coverage policies that determine whether and under what circumstances Medicare will pay for medical services, procedures, durable medical equipment (DME), laboratory tests, and injectable drugs administered in medical settings across the United States. It's important to note that this connector covers Part B coverage only — it does not include Medicare Part D prescription drug formularies or Part A inpatient hospital coverage.

The connector provides multiple tool categories for different coverage research needs:

  • National coverage tools include:
    • search_ncds for finding official nationwide coverage policies,
    • search_nca_cals for tracking coverage analyses and letters
    • search_medcac_meetings for advisory committee discussions
    • search_technology_assessments for clinical evidence reviews.
  • Local coverage tools include:
    • search_lcds for regional coverage policies by Medicare Administrative Contractors (MACs)
    • search_proposed_lcds for pending policy changes
    • search_articles for detailed billing and coding guidance with CPT/HCPCS codes and ICD-10 requirements.

Detail retrieval tools like get_ncd, get_nca, and get_cal fetch complete policy documents including coverage criteria, indications, limitations, effective dates, and documentation requirements. Helper tools include get_contractors for identifying MACs by region, whats_new_national and whats_new_local for monitoring recent policy changes, and sad_exclusion_list for checking self-administered drug exclusions.

On the provider side, the connector accesses structured data from the CMS Medicare Coverage Database API, retrieving policy documents, contractor information, billing codes, medical necessity criteria, and revision histories directly from CMS's official repository. Data returned from these APIs may be governed by third-party license agreements, including those available here.

Who should use the CMS Coverage integration

  • Healthcare Providers & Physicians: Verify coverage for procedures, understand medical necessity requirements, and ensure compliance with Medicare billing policies before providing services
  • Medical Coders & Billers: Access detailed billing articles with CPT/HCPCS codes, ICD-10 diagnosis codes, modifiers, and documentation requirements for accurate claims submission
  • Healthcare Compliance Officers: Monitor policy changes, track coverage updates, and ensure organizational adherence to Medicare coverage guidelines
  • Prior Authorization Specialists: Research coverage criteria, medical necessity requirements, and documentation standards for authorization requests
  • Durable Medical Equipment (DME) Suppliers: Look up LCD coverage policies for equipment like wheelchairs, oxygen systems, and CPAP devices by geographic region
  • Healthcare Policy Researchers: Analyze coverage trends, compare regional LCD variations, and track national coverage decision-making processes
  • Medical Affairs & Market Access Teams: Research coverage landscapes for medical devices, procedures, and treatments to inform commercialization strategies
  • Clinical Trial Investigators: Verify Medicare coverage status for procedures and services used in clinical research protocols

Setting up the CMS Coverage integration

For Organization Owners (Team and Enterprise)

  1. Navigate to Admin settings > Connectors
  2. Click "Browse connectors"
  3. Click “CMS Coverage”
  4. Click “Add to your team”

For Individual Claude Users

  1. Navigate to Settings > Connectors
  2. Find “CMS Coverage”
  3. Click “Connect”

Learn about finding and connecting tools in Claude.

For Claude Code Users

  1. Command: /plugin marketplace add anthropics/healthcare
  2. Command: /plugin install cms-coverage@healthcare
  3. Restart Claude Code
  4. Verify that the server is connected with /mcp

Example use cases

Pre-Service Coverage Verification

  • Healthcare providers need to verify Medicare coverage before performing procedures or prescribing equipment to avoid claim denials and ensure patients understand their coverage.

  • Sample Prompts:

Does Medicare cover continuous glucose monitoring for type 2 diabetes patients?

What are the medical necessity criteria for home oxygen therapy in California?

Find the LCD for power wheelchairs in my region and tell me what documentation is required

Is sacral nerve stimulation covered by Medicare for urinary incontinence?

Billing & Coding Compliance

  • Medical coders and billers need specific HCPCS codes, ICD-10 diagnosis codes, and billing requirements to submit clean claims and avoid denials.
  • Sample Prompts:

What are the covered ICD-10 codes for diabetes self-management training?

Find the billing article for home oxygen equipment and show me the required HCPCS codes

What modifiers are required for billing wheelchair accessories in Texas?

Show me the documentation requirements for billing cardiac rehabilitation services

Policy Monitoring & Updates

  • Compliance officers and healthcare administrators need to stay current with coverage policy changes that affect their practice or organization.
  • Sample Prompts:

What Medicare coverage policies have changed in the last 30 days?

Show me recent LCD updates for my Medicare contractor

Have there been any new NCDs published for cardiovascular procedures this quarter?

Are there any proposed LCDs for laboratory testing that I should review?