Loading

Using the Function Connector in Claude

Set up and use the Function integration with Claude to securely view lab test results, ask health questions, and get nutrition plans.

10 minClaude

The Function integration allows Function members to securely view their lab test results, ask health questions, and get nutrition plans. This article explains how to set up and use the Function integration with Claude.

The Function integration relies upon Claude's ability to use remote connectors.

What this integration provides

Function members can securely see a summary of their lab results, ask health questions, and access their nutrition plans. Function includes 160+ lab tests per year to monitor 1,000+ diseases, help uncover possible causes of unexplained symptoms, and create a roadmap for feeling your best. Test your heart, hormones, thyroid, liver, kidneys, toxins, nutrients, inflammation, autoimmunity, immunity and more.

With this connector, you can:

  • See an at-a-glance summary of your lab results by category
  • Understand which health areas may need more attention
  • Get nutrition plans informed by your lab results

Who should use the Function integration

Function members interested in asking health questions in Claude. The Function Health connector is available to Claude Pro, Max, and Ultra users in the United States.

For more details on accessing the integration, see Function Health's MCP Server Documentation.

Setting up the Function integration

For Individual Claude Users

  1. From Claude.ai or the Claude Desktop App, navigate to Settings > Connectors (Note: initial connector set-up cannot be completed from the Claude Mobile app)
  2. Find "Function Health"
  3. Click "Connect"
  4. Follow the instructions to log in with your Function credentials

Learn about finding and connecting tools in Claude.

For technical details of the Function integration, see the Function MCP Server Documentation.

Example use cases

Get a health summary:

Summarize my overall Function lab results

Decide where to focus:

Which health categories are most out of range in my labs?

Review nutrition plans:

Show me my nutrition plan.

Get answers to health questions:

How's my heart health?

Track progress over time:

How have my lab results changed since my last Function test?

How does Claude protect my data privacy and safety?

Your health information is personal. That's why we've built Claude to work with integrations like Function with privacy and user empowerment at the core.

Connected only with your consent

Claude connects to Function only when you explicitly choose to enable the integration. Anthropic's Consumer Health Data Privacy Policy describes exactly how we collect, use, and protect your information—so you always know what to expect. We also protect sensitive health data from inadvertent sharing to other integrated connectors by requiring you to consent to each integration in conversations where Function data is being discussed.

Minimal data, maximum relevance

When you ask a health-related question, Claude pulls only the data it needs to answer that specific question. Your full health record isn't accessed unless it's relevant to what you're asking.

Your conversations stay private

Chats that use the Function integration are not used to train our models. We've designed our memory feature so that Claude does not use sensitive health data in future conversations, while still keeping in mind your areas of concern to inform your conversations.

Empowering you, not replacing your doctor

Claude is designed to help you better understand and take ownership of your healthcare journey — not to provide medical advice, diagnoses, or treatment recommendations. Always consult your physician for medical decisions.