Loading

Using the HealthEx Connector in Claude

Using the HealthEx Connector in Claude

15 minClaude

HealthEx connects Claude to your personal health records from all your care providers. This article explains how to set up and use the HealthEx integration with Claude to understand and manage your health data.

The HealthEx integration relies upon Claude's ability to use remote connectors.

For more details about this integration, see HealthEx’s Connector Support Guide.

What this integration provides

HealthEx allows you to connect Claude to your health records, securely pulling data from all your care providers into one place. Ask Claude to summarize your health, understand lab results, help prep for your next doctor's visit, and guide your daily routine. Setup takes minutes: Verify your identity using biometrics and a government ID to ensure only you are getting access to your own health data then connect your healthcare portal logins. Currently free, HealthEx is a Patient-First Privacy platform that follows the HIPAA Privacy Rule and is SOC2 compliant.

Who should use the HealthEx integration

The HealthEx connector is for patients, including:

  • Individuals managing chronic conditions (diabetes, heart disease, autoimmune illness, etc.)
  • Individuals coordinating care across multiple providers or systems
  • Individuals preparing for procedures, follow-ups, or second opinions
  • Health-literate individuals wanting clearer explanations of labs, imaging, and notes
  • Biohackers or proactive wellness users seeking deeper insight into their history
  • People navigating new diagnoses or confusing medical documentation
  • Any individual looking to better manage their health and take control of their health journey

Who can access the HealthEx integration

The HealthEx connector is available to Claude Pro, Max, and Ultra users in the United States at no additional charge. Consumers complete CLEAR-powered identity verification and provide explicit, revocable consent before any clinical records are retrieved. HealthEx uses CLEAR to verify your identity, but doesn't share biometric data or ID information with Claude.

Key requirements across all HealthEx connector users:

  • CLEAR-verified identity is required before any record retrieval.
  • Explicit, task-scoped consent governs all data access.
  • You can view, limit, or revoke permissions at any time.
  • HealthEx applies a privacy-first, minimum-necessary access model, with data retrieved only when requested.

For more details on accessing the integration, see HealthEx’s Connector Support Guide.

Example use cases

The HealthEx connector helps people understand, organize, and act on their own health through clear, personalized insights grounded in their real medical history.

Get an overview:

Show me a summary of my health records.

Learn about your health:

Help me understand my most recent lab results.

Plan your care:

What questions should I ask my doctor at my next visit?

Guide your daily routine:

What types of exercise would be best for me?

Setting up the HealthEx integration in Claude

For Individual Claude Users

  1. From Claude.ai or the Claude Desktop App, navigate to Settings > Connectors (Note: initial connector set-up cannot be completed from the Claude Mobile app)
  2. Find “HealthEx”
  3. Click “Connect”
  4. Choose whether to grant permission for Claude to access HealthEx
  5. Follow HealthEx’s instructions to complete CLEAR-powered identity verification and provide explicit, revocable consent before any clinical records are retrieved (See How to securely connect to your HealthEx account for more details)

Learn about finding and connecting tools in Claude.

For technical details of the HealthEx integration, see HealthEx’s MCP Server Documentation.

How to securely connect to your HealthEx account

Setup can take a few minutes. Users will need a phone, a valid US government ID, and logins for health portals.

  1. Click get started
  2. Begin with identity verification by clicking Verify with CLEAR
    1. You will typically need to enter a phone number, email address, take a selfie, and take a picture of the front and back of your valid US government ID.
    2. CLEAR will transition you to your phone from the desktop via a text code or QR code. Once you are done, you will automatically be transitioned back to the HealthEx Connector experience on the desktop.
  3. Next, you will be asked to consent to access and connect your health records
    1. You will authorize HealthEx to access your records on your behalf for up to 1 year. You have the ability to withdraw your consent at any time.
    2. You will authorize that Claude can connect to your data for up to 1 year for any conversations that will access the HealthEx MCP server. You can disconnect the HealthEx Connector at any time and/or withdraw consent at any time.
  4. Next, you will review and log in to health systems where records were automatically found
    1. You can login to your health portals one by one.
    2. If you do not have a specific login available or do not want to include a set of records, you can choose Skip Records from this Provider
    3. When you login to each portal, you will be asked to consent for your provider to give HealthEx access–this is expected.
      1. For EPIC sites, data sets are checked by default and you can unselect any items you wish to not include. Then you will need to select a duration–you can select any timeframe here.
  5. Next, you have the option to Add a Provider to create a complete set of your health records.
    1. Search for a clinic name or health system where you have received care. The ones closest to you will populate at the top of the search results
    2. Select one and login. You will do this with each provider you add.
    3. Add as many providers to create your complete list
  6. Next, you will review your complete list and click Access Records
    1. In the background, HealthEx will be retrieving records and preparing them for use in Claude. This can take anywhere from 10-30 minutes given the types and size of the health records.
  7. Lastly, click Finish and Return to Claude
    1. You are done with your part. We will notify you via email as soon as your records are connected to Claude so you can begin your first conversation.

How does Claude protect my data privacy and safety?

Your health information is personal. That's why we've built Claude to work with integrations like HealthEx with privacy and user empowerment at the core.

Connected only with your consent

Claude connects to HealthEx only when you explicitly choose to enable the integration. Anthropic’s Consumer Health Data Privacy Policy describes exactly how we collect, use, and protect your information—so you always know what to expect. We also protect sensitive health data from inadvertent sharing to other integrated connectors by requiring you to consent to each integration in conversations where HealthEx data is being discussed.

Minimal data, maximum relevance

When you ask a health-related question, Claude pulls only the data it needs to answer that specific question. Your full health record isn't accessed unless it's relevant to what you're asking.

Your conversations stay private

Chats that use the HealthEx integration are never used to train our models. We’ve designed our memory feature so that Claude does not use sensitive health data in future conversations, while still keeping in mind your areas of concern to inform your conversations.

Empowering you, not replacing your doctor

Claude is designed to help you better understand and take ownership of your healthcare journey — not to provide medical advice, diagnoses, or treatment recommendations. Always consult your physician for medical decisions.