Loading

Using the ICD-10 Connector in Claude

Using the ICD-10 Connector in Claude

5 minClaude

The ICD-10 connector gives Claude access to ICD-10-CM diagnosis codes and ICD-10-PCS procedure codes (2026 edition), enabling healthcare organizations to search, validate, and explore medical coding hierarchies required for HIPAA-compliant billing and clinical documentation. This article explains how to set up and use the ICD-10 integration with Claude to streamline medical coding and billing compliance workflows.

The ICD-10 integration relies upon Claude's ability to use remote connectors.

What this integration provides

This integration provides access to the 2026 International Classification of Diseases, 10th Revision code sets used in the United States healthcare system. ICD-10 is based on the World Health Organization (WHO) classification system, with ICD-10-CM (Clinical Modification) authorized by WHO and developed by the CDC's National Center for Health Statistics (NCHS) for diagnosis coding, and ICD-10-PCS (Procedure Coding System) developed by CMS for inpatient procedure coding. Both code sets are HIPAA-mandated standards that became effective October 1, 2015, and are updated annually. The FY 2026 release includes over 550 diagnosis code changes (487 additions, 28 deletions, 38 revisions) and became effective October 1, 2025, for patient encounters and discharges through September 30, 2026.

This connector provides tools that access ICD-10-CM and ICD-10-PCS codes.

  • search_codes finds diagnosis or procedure codes by description or by code. Search diagnoses by disease name or medical terminology (e.g., "diabetes", "myocardial infarction", "breast cancer") and procedures by anatomical terms and root operations (e.g., "appendix", "resection", "percutaneous endoscopic" for laparoscopic procedures), because PCS uses standardized terminology rather than common procedure names. Search by exact code or prefix to explore a code family (e.g., "E11" for Type 2 diabetes codes, "0DT" for gastrointestinal resection procedures). By default, description searches return only HIPAA-valid codes and exclude category headers that cannot be billed.
  • lookup_code retrieves complete details for a specific code when the exact code is known (e.g., "E11.65", "0DTJ4ZZ"), returning short and long descriptions plus HIPAA transaction validity status.
  • validate_code checks whether a code exists in the database and confirms its validity for HIPAA-covered transactions, distinguishing between billable codes and category headers.
  • get_hierarchy retrieves the full code family tree under a category prefix (e.g., "E11" returns all 117 Type 2 diabetes codes), showing parent-child relationships and complication progressions.
  • get_by_category navigates diagnosis codes by chapter (single letter like "E" for Endocrine diseases) or 3-character category (e.g., "E11" for Type 2 Diabetes).
  • get_by_body_system retrieves ICD-10-PCS procedure codes for specific anatomical systems using the body system character, usually the second character of the code (e.g., "0" for Central Nervous System, "D" for Gastrointestinal).

On the provider side, the connector accesses a locally stored database of the 2026 ICD-10-CM and ICD-10-PCS code sets published by CMS and CDC/NCHS. The database includes code structure (chapter, category, subcategory), short and long descriptions, and HIPAA transaction validity flags. ICD-10-CM codes are 3-7 alphanumeric characters documenting diagnoses; ICD-10-PCS codes are exactly 7 alphanumeric characters documenting inpatient procedures. Category header codes (shorter codes like "E11" or "E11.3") serve as organizational groupings and are NOT valid for billing—only fully specified codes with maximum detail are HIPAA-compliant.

Who should use the ICD-10 integration

  • Medical Coders & Health Information Management Professionals: Search and validate diagnosis and procedure codes for accurate medical record documentation, ensure code specificity meets billing requirements, verify HIPAA transaction validity, and explore code hierarchies to select the most appropriate codes.
  • Revenue Cycle Management Teams & Billing Specialists: Validate code accuracy before claim submission to reduce denials, verify codes are valid for the current fiscal year (FY 2026), identify codes requiring additional documentation specificity, and ensure compliance with payer coding requirements.
  • Clinical Documentation Improvement (CDI) Specialists: Query physicians for more specific documentation when codes lack required detail, identify incomplete or non-specific codes that may result in claim denials, ensure documentation supports the most accurate and specific ICD-10 codes, and track code hierarchy relationships for comorbidity and complication coding.
  • Healthcare IT & EHR Integration Teams: Build and maintain code validation logic in electronic health record systems, implement automated code suggestion features based on clinical documentation, create coding reference tools integrated into clinical workflows, and ensure coding databases are updated with annual ICD-10 revisions.
  • Medical Auditors & Compliance Officers: Audit coded medical records for accuracy and specificity, identify patterns of coding errors or undercoding, verify compliance with CMS coding guidelines and HIPAA standards, and conduct retrospective reviews of diagnosis and procedure coding quality.
  • Healthcare Data Analysts & Population Health Teams: Analyze disease prevalence and treatment patterns using standardized ICD-10 codes, track diagnosis trends across patient populations, conduct outcomes research using procedure codes, and support quality reporting and value-based care initiatives with accurate coded data.

Setting up the ICD-10 integration

For Organization Owners (Team and Enterprise)

  1. Navigate to Organization settings > Connectors
  2. Use the Add button to browse all available connectors, then find ICD-10 Codes and add it for your team

For Individual Claude Users

  1. Open ICD-10 Codes in the connectors directory
  2. Connect it to Claude

Learn about finding and connecting tools in Claude.

For Claude Code Users

  1. Command: /plugin marketplace add anthropics/healthcare
  2. Command: /plugin install healthcare@healthcare
  3. Restart Claude Code
  4. Verify that the ICD10 Codes server is connected with /mcp

Example use cases

Medical Coding & Documentation Accuracy

  • Scenario: Coders and CDI specialists ensuring accurate, specific code selection for billing and documentation
  • Sample Prompts:
  • “Find all ICD-10 codes for Type 2 diabetes with complications. Show me the complete hierarchy”
  • “Validate code E11.65 for HIPAA billing. Is this code specific enough or is it a category header?”
  • “Search for diagnosis codes related to hypertension with chronic kidney disease”
  • “What ICD-10-PCS codes exist for laparoscopic appendectomy? Search procedures for 'appendix' and 'percutaneous endoscopic'”

Billing Compliance & Claims Processing

  • Scenario: Revenue cycle teams validating codes before claim submission to prevent denials
  • Sample Prompts:
  • “Is E11.9 valid for HIPAA transactions? What's the full description?”
  • “Search for all myocardial infarction diagnosis codes that are valid for billing”
  • “Find procedure codes for coronary artery bypass graft by searching code prefix '021'”
  • “Validate this procedure code 0DTJ4ZZ - is it valid for inpatient hospital billing?”

Clinical Documentation Improvement & Audit

  • Scenario: CDI specialists and auditors reviewing documentation specificity and code appropriateness
  • Sample Prompts:
  • “Show me the hierarchy of breast cancer diagnosis codes to identify if we're using the most specific code”
  • “Search for diabetes codes with retinopathy complications - which codes distinguish between severity levels?”
  • “What ICD-10 codes exist in the category E08 for diabetes due to underlying condition?”
  • “Find all gastrointestinal resection procedures by body system. Are we coding to the appropriate specificity level?”