Loading

Using the Medidata Connector in Claude

Set up and use the Medidata integration with Claude to streamline platform support and optimize site selection for clinical trials.

3 minClaude

Medidata is a leading provider of clinical trial solutions to the life sciences industry. This article explains how to set up and use the Medidata integration with Claude to streamline platform support and optimize site selection.

The Medidata integration relies upon Claude's ability to use remote connectors.

What this integration provides

This connector gives Medidata customers the ability to connect Claude to their Medidata platform data. Today, the connector supports two key use cases, and Medidata will continue to add more functionality regularly:

  • Site Ranking: Allows Medidata's Intelligent Trials customers to predict which sites align with their enrollment goals during their protocol/study planning process. This service gives Claude access to aggregated historical operational enrollment data, population/country data, and standardized site data. This service takes various inputs on the planned phase, indication, etc., and ranks sites based on predicted enrollment rate to help inform the site selection strategy for a disease area of interest or a planned study. Users can then use the predicted sites to perform deeper analysis using Claude.
  • Platform Help: This service gives Claude access to Medidata’s Knowledge Hub documentation (i.e. documentation and FAQs on Medidata’s products) around how to use the various products available in the Medidata platform. Claude users will be able to ask and query to find the answers to their questions about the platform, and integrate that information with their own internal documents/policies.

Who should use the Medidata integration

  • Clinical Feasibility Lead / Strategist: Define global site criteria and analyze historical data to determine optimal patient access. Craft the initial feasibility survey instruments and validate that the proposed site list aligns with specific recruitment goals and protocol requirements.

  • Study Manager: Review final site recommendations to ensure the geographic footprint remains balanced and cost-effective. Act as the final decision-maker for site approvals by weighing scientific prestige against potential regulatory startup delays to maintain the global enrollment timeline.

  • Site Selection Manager/Specialist: Lead data-mining activities by synthesizing information from internal databases and public registries to build preliminary site and investigator lists. Manage the distribution and analysis of feasibility surveys to transform site responses into ranked selection packs for sponsor review.

  • Country Manager: Validate proposed site lists by leveraging local networks to vet investigator interest and current workload. Oversee local Site Qualification Visits and confirm that facilities possess the physical infrastructure and staff capacity required for protocol execution.

Who can access the Medidata integration

All Medidata platform users can access the Platform Help service. Access to Site Ranking service is limited to subscribed customers of Medidata’s Intelligent Trials/Study Feasibility application, and their subscription access must match any queries.

More details on accessing the integration can be found in Medidata’s MCP Server Documentation [link].

Setting up the Medidata integration

For Organization Owners (Team and Enterprise)

  1. Navigate to Admin settings > Connectors
  2. Click "Browse connectors"
  3. Click “Medidata”
  4. Click “Add to your team”

For Individual Claude Users

  1. Navigate to Settings > Connectors
  2. Find “Medidata”
  3. Click “Connect”
  4. Follow the instructions to describe authentication process

Learn about finding and connecting tools in Claude.

For Claude Code Users

  1. Connect Medidata in Claude by following the steps above
  2. Sign in to Claude Code with the same Claude account (run /login to switch accounts), then restart Claude Code
  3. Run /mcp and check that the connector appears in the claude.ai section of the list (if it isn't shown, select Show unused connectors at the end of that section)

Learn about using connectors from Claude in Claude Code.

Technical details of the Medidata integration can be found in Medidata’s MCP Server Documentation [link].

Example use cases

Site Ranking use cases:

  • “What are the top ‘n’ predicted high performing sites for my core criteria i.e. within phase & indication of interest?”
  • “What are the top ‘n’ predicted high performing sites based on more granular study criteria i.e. including age & eligibility, no. of study arms, etc.”
  • “Which sites rank in the top 25% for predicted performance based on my specified criteria?”
  • “What is the physical address of the top performing site(s) in indication X?”
  • “Which sites are located in the country (s) of interest?”
  • “What is the geographical distribution (no. of sites by countries or regions) of the top performing sites?”
  • “Can you research which sites have access to advanced neuroimaging equipment like tau PET and the capability to perform lumbar punctures?”

Platform Help use cases:

  • “How do I create a derived dataset in Data Connect?”
  • “How do I configure edit checks for Rave EDC?”
  • “When is the last release of Clinical Data Studio and what features did it include?”
  • “We need to import external lab data into Data Connect. How do I do this and ensure alignment with our SOPs?”