Loading

Using the NPI Registry Connector in Claude

Set up and use the NPI Registry integration with Claude to validate, look up, and search US healthcare provider credentials in the CMS NPPES registry.

15 minClaude

The NPI Registry connector gives Claude access to the CMS National Plan and Provider Enumeration System (NPPES) to validate, look up, and search healthcare providers in the United States by their National Provider Identifier (NPI). This article explains how to set up and use the NPI Registry integration with Claude to search and verify US healthcare provider credentials.

An NPI record is not proof of a license. CMS warns that issuing an NPI does not ensure or validate that a provider is licensed or credentialed. The license numbers and states on a record are what the provider reported. To confirm that a license is active, check with the state licensing board.

The NPI Registry integration relies upon Claude's ability to use remote connectors.

What this integration provides

The NPI Registry connector provides programmatic access to the Centers for Medicare & Medicaid Services (CMS) NPPES NPI Registry API v2.1. The National Provider Identifier (NPI) is a unique 10-digit identification number required under HIPAA for covered healthcare providers in the United States. This connector enables users to validate NPI numbers, retrieve comprehensive provider information, and search the registry containing millions of individual providers (NPI-1) and organizations (NPI-2) including physicians, nurses, therapists, hospitals, clinics, and pharmacies.

The connector provides three core tools that access different NPPES endpoints:

  • npi_validate performs instant local validation of NPI format and Luhn check digit without making an API call
  • npi_lookup retrieves complete provider records by NPI number including credentials (MD, DO, RN, PA-C, etc.), primary specialty/taxonomy codes, state license numbers, practice addresses, phone numbers, and enumeration status
  • npi_search enables discovery of providers through flexible queries combining first/last name, organization name, location (city/state/ZIP), specialty/taxonomy descriptions, and supports wildcards and name alias expansion. The provider-side data accessed includes self-reported information from NPPES enrollment records such as legal business names, practice locations, NUCC healthcare provider taxonomy classifications, state licensing information, mailing addresses, and optional health information exchange endpoints.

Who should use the NPI Registry integration

  • Healthcare Administrators: Verify provider credentials, validate billing information, and maintain accurate provider directories for insurance networks and health systems
  • Clinical Research Coordinators: Validate US-based clinical trial investigators' credentials and verify their medical specialties and practice locations
  • Healthcare IT Developers: Build provider lookup features, validate NPI numbers in EHR systems, and integrate provider verification into healthcare applications
  • Medical Affairs Teams: Identify and locate key opinion leaders, build physician networks, and conduct competitive intelligence on provider affiliations
  • Compliance Officers: Review the license numbers and states on a provider's record, validate NPIs for regulatory submissions, and audit provider enrollment data
  • Healthcare Recruiters: Find providers by specialty and location, identify practice affiliations, and verify credentials during candidate screening
  • Health Services Researchers: Analyze provider distribution patterns, study specialty availability by geographic region, and access provider taxonomy data

Setting up the NPI Registry integration

For Organization Owners (Team and Enterprise)

  1. Navigate to Admin settings > Connectors
  2. Click "Browse connectors"
  3. Click “NPI Registry”
  4. Click “Add to your team”

For Individual Claude Users

  1. Navigate to Settings > Connectors
  2. Find “NPI Registry”
  3. Click “Connect”

Learn about finding and connecting tools in Claude.

For Claude Code Users

  1. Command: /plugin marketplace add anthropics/healthcare
  2. Command: /plugin install npi-registry@healthcare
  3. Restart Claude Code
  4. Verify that the server is connected with /mcp

Example use cases

Provider Credential Verification

  • Validate the credentials, specialty, and practice location of a healthcare provider before onboarding, contracting, or referral.
  • Sample Prompts:

Validate NPI 1043248818 and show me their credentials and specialty

Look up the provider with NPI 1679576722 and show me the license numbers and states on their record

Check if NPI 1234567893 is valid and what type of provider it belongs to

Provider Discovery by Specialty and Location

  • Find healthcare providers in specific geographic areas by their medical specialty to build networks, identify referral partners, or analyze provider availability.
  • Sample Prompts:

Find all cardiologists practicing in Boston, Massachusetts

Search for nurse practitioners in ZIP code 90210

Show me orthopedic surgeons in California with their practice addresses

Find all general acute care hospitals in New York

Clinical Trial Investigator Verification

  • Verify that clinical trial investigators are legitimate US healthcare providers with appropriate credentials and active status.
  • Sample Prompts:

I have a clinical trial investigator named Dr. Sarah Johnson in Minnesota. Can you find her NPI and verify her credentials?

Find the NPI record for principal investigator John Smith, MD, an oncologist in Texas, and show me the specialty, license number, and license state it lists

Find the NPI and specialty for Dr. Robert Chen who lists Mayo Clinic as his affiliation