Loading

Using the Open Targets Connector in Claude

Set up and use the Open Targets integration with Claude to explore supporting data, prioritize drug targets, and assess disease associations.

10 minClaude.ai

This connector provides access to the Open Targets Platform for identifying and prioritizing therapeutic drug targets based on disease associations. This article explains how to set up and use the Open Targets integration with Claude to more quickly explore supporting data and prioritize drug targets and assess disease associations.

The Open Targets integration relies upon Claude's ability to use remote connectors.

What this integration provides

The Open Targets connector provides a purpose-built interface and instruction to access and interpret the data and analyses within the Open Targets Platform.

The Open Targets Platform is a comprehensive tool that supports systematic identification and prioritization of potential therapeutic drug targets, integrating publicly available datasets to build and score target-disease associations. It also integrates relevant annotation information about targets, diseases/phenotypes, drugs, variants, GWAS and molecular QTL studies, and credible sets as well as their most relevant relationships.

This tool makes the Open Targets Platform GraphQL API accessible as read-only, and includes all sources listed in the Open Targets Platform documentation.

Who should use the Open Targets integration

  • Target Discovery Scientists: Identifying novel therapeutic targets
  • Research Directors/Team or Project Leads/Portfolio Managers: Strategic decision-making and portfolio management
  • Academic researchers at all levels: contrasting their data against existing data, e.g. viewing associations evidence and prioritization analyses for a list of targets they have generated
  • Bioinformaticians/Data Engineers/Machine Learning Engineers/R&D IT teams: Integrating Open Targets data with proprietary datasets, building internal data platforms and solutions, training models on biological data

Who can access the Open Targets integration

The Open Targets Platform data available through the connector is available for academic and commercial use. Open Targets Platform is marked with CC0 1.0; this dedicates the data to the public domain, allowing downstream users to consume the data without restriction. For more information, refer to the Open Targets Platform licensing documentation.

The connector code itself is licensed with Apache 2.0.

More details on accessing the integration can be found in Open Targets’ MCP Server Documentation.

Setting up the Open Targets integration

For Organization Owners (Team and Enterprise)

  1. Navigate to Admin settings > Connectors
  2. Click "Browse connectors"
  3. Click “Open Targets”
  4. Click “Add to your team”

For Individual Claude Users

  1. Navigate to Settings > Connectors
  2. Find “Open Targets”
  3. Click “Connect”

Learn about finding and connecting tools in Claude.

For Claude Code Users

  1. Command: /plugin marketplace add anthropics/life-sciences
  2. Command: /plugin install open-targets@life-sciences
  3. Restart Claude Code
  4. Verify that the server is connected with /mcp

Technical details of the Open Targets integration can be found in Open Targets’ MCP Server Documentation.

Example use cases

Target Discovery Researcher Studying a Disease

  • A neuroscience researcher at a pharmaceutical company’s early discovery team, exploring novel therapeutic targets for Alzheimer’s disease. They need to assess which targets show the strongest evidence of association with the disease and understand the types of supporting evidence. They may then want to further prioritize targets based on the evidence.
  • Example Prompt:

What are the top five targets associated with Alzheimer disease?

  • The Platform provides a ranked list of targets based on overall association scores and a breakdown of the evidence across multiple data types. From there, they can ask further questions about the targets and the evidence.

Statistical Geneticist Browsing Studies

  • A statistical geneticist at an academic research institute is investigating genetic variants associated with early onset Alzheimer’s disease. They are reviewing existing genetic evidence for PSEN1 and need to understand what genome wide association studies (GWAS) have been conducted and the most likely causal variants, which populations were studied, and how these findings compare across studies.
  • Example Prompt:

Do you have any GWAS evidence for PSEN1? What studies are there?

  • The Platform can provide a list of studies and credible sets containing PSEN1 with variant-level information and study metadata, and links to original publications. The user can further query the information in these studies and credible sets.

Target Prioritisation Using Safety Data

  • A translational scientist on a target selection committee is evaluating potential drug targets for an anti-inflammatory programme. They need to understand the safety profile associated with targeting this protein to inform risk-benefit discussions, including known adverse events and safety issues, evidence from clinical trials, post-marketing surveillance, and genetic studies.
  • Example Prompt:

Are there known safety events associated with targeting PTGS2?

  • The Platform provides comprehensive safety information from multiple sources, which the user can explore in more detail, and compare information for different targets.