Loading

Using the Owkin Connector in Claude

Set up and use the Owkin integration with Claude to access Pathology Explorer, an Owkin AI agent that transforms H&E pathology slides into queryable insights for drug discovery and clinical research.

15 minClaude

The Owkin connector powers Pathology Explorer, an Owkin AI agent that transforms H&E pathology slides into queryable insights for drug discovery and development and clinical research. This article explains how to set up and use the Owkin integration with Claude to accelerate pathology-driven research.

The Owkin integration relies upon Claude's ability to use remote connectors.

What this integration provides

Owkin builds AI agents for biology to accelerate drug discovery, de-risk and accelerate clinical trials. The Owkin connector gives Claude access to Pathology Explorer, an Owkin agent that transforms H&E slides from the TCGA database into granular, queryable insights. Researchers can use it to automatically detect cell types from pathology images, spatially analyze tumor micro-environments, and validate hypotheses through cohort-level survival analysis, accelerating and de-risking drug discovery and development.

The Pathology Explorer offers a range of capabilities, allowing Claude to analyze histopathological slides. Below is an extended description of the slide-level features provided by the model.

Count and density features

For each cell type (lymphocytes, neutrophils, plasmocytes, fibroblasts, eosinophils, cancer cell), the model provides:

  • count_{cell_type}: The total number of cells of the specified type detected in the slide.
  • global_density_{cell_type}: The density of the specified cell type per unit area of the tissue.

Morphological features of the nucleus

For each cell type, the model provides:

  • mean_area_{cell_type}: The average area of the nuclei of the specified cell type in the slides.
  • mean_circularity_{cell_type}: The average circularity of the nuclei of the specified cell type in the slides.
  • mean_perimeter_{cell_type}: The average perimeter of the nuclei of the specified cell type in the slides.

Spatial organization features

For three types of regions (tumor, tumor core and tumor core stroma), the model provides for each cell type:

  • density_{cell_type}_in_{region}: The density of the specified cell type within the specified region.

For each region, the model also provides:

  • area_{region}: The area of the specified region in the slide.

In addition, for a selection of biologically relevant cell-cell interactions, the model provides:

  • average_co_occurrence_{cell_type}_{cell_type2}_rad_20.0um: The average co-occurrence of the two specified cell types nuclei within a radius of 20 micrometers.

The model also computes the tils_diffusivity, a metric for quantifying the tumor-infiltrating lymphocytes diffusivity for the slide.

Available cohorts from the dataset

The features are available on the following TCGA cohorts:

  • TCGA_ACC
  • TCGA_BLCA
  • TCGA_BRCA
  • TCGA_CESC
  • TCGA_CHOL
  • TCGA_COAD
  • TCGA_DLBC
  • TCGA_ESCA
  • TCGA_HNSC
  • TCGA_KICH
  • TCGA_KIRC
  • TCGA_KIRP
  • TCGA_LIHC
  • TCGA_LUAD
  • TCGA_LUSC
  • TCGA_MESO
  • TCGA_OV
  • TCGA_PAAD
  • TCGA_PRAD
  • TCGA_READ
  • TCGA_SARC
  • TCGA_STAD
  • TCGA_THCA
  • TCGA_THYM
  • TCGA_UCEC
  • TCGA_UCS

Who should use the Owkin integration

Pharma researchers and healthcare providers (Research Use Only), for example:

  • Translational and immuno-oncology researchers
  • Novel drug discovery teams
  • Drug development and biomarker discovery teams
  • Digital pathology research groups
  • Companion diagnostic development groups

Who can access the Owkin integration

Prerequisites to access the connector are:

More details on accessing the integration can be found in Owkin’s MCP Server Documentation.

Setting up the Owkin integration

For Organization Owners (Team and Enterprise)

  1. Navigate to Admin settings > Connectors
  2. Click "Browse connectors"
  3. Click “Owkin”
  4. Click “Add to your team”

For Individual Claude Users

  1. Navigate to Settings > Connectors
  2. Find “Owkin”
  3. Click “Connect”
  4. Follow the instructions to enter your Owkin credentials to authenticate

Learn about finding and connecting tools in Claude.

For Claude Code Users

  1. Connect Owkin in Claude by following the steps above
  2. Sign in to Claude Code with the same Claude account (run /login to switch accounts), then restart Claude Code
  3. Run /mcp and check that the connector appears in the claude.ai section of the list (if it isn't shown, select Show unused connectors at the end of that section)

Learn about using connectors from Claude in Claude Code.

Technical details of the Owkin integration can be found in Owkin’s MCP Server Documentation.

Example use cases

Refine patient stratification. Identify patient subgroups that generalist models miss through granular profiling of 6 distinct cell types (including understudied populations like neutrophils and eosinophils). Leverage spatial organization analysis to characterize TME structures and phenotypes beyond simple counts.

Example prompt:

I'm looking for Lung Adenocarcinoma patients that might be resistant to immunotherapy. Are there cases with low immune infiltration in the TCGA cohort?

Visualize whole-slide images. Build confidence in the model output by retrieving whole-slide images directly within the chat interface.

Example prompt:

Find the slide the most enriched in eosinophils from cohort TCGA_BRCA and plot it.

Assess prognostic value of H&E based markers. Test clinical hypotheses by performing survival analysis on your cohorts, by splitting patients based on features such as specific cell densities or spatial scores.

Example prompt:

Is the density of plasmocytes associated with overall survival in bladder carcinoma?

Extract quantitative evidence for reproducibility. Build trust in AI-generated insights by retrieving the underlying raw data for independent verification or downstream analysis.

Example prompt:

Export the breakdown of all cell types for patient TCGA-A2-A0YI-01Z-00-DX1.1CF2EC2D-C722-467F-8832-409B823E8D8F.svs in parquet format, so I can reproduce this analysis.

Understand Owkin’s Pathology Explorer capabilities and context. Gain transparency into the model by querying its technical specifications directly. Learn about the supported cell types, the pan-cancer training dataset and more, to ensure the model is appropriate for your research question.

Example prompt:

Can you provide an overview of Owkin’s Pathology Explorer model and its capabilities?