Loading

Using the PubMed Connector in Claude

Set up and use Claude's PubMed integration for access to millions of biomedical research articles and clinical studies.

8 minClaude

The PubMed integration provides access to millions of biomedical research articles and clinical studies, allowing Claude to access abstracts and full papers to clarify experimental approaches, identify key findings, determine novelty and applicability, and surface specific papers for deeper exploration. This article explains how to set up and use the PubMed integration with Claude to accelerate your research workflows.

The PubMed integration relies upon Claude's ability to use remote connectors.

What this integration provides

The PubMed integration connects Claude directly to the PubMed database maintained by the U.S. National Library of Medicine. With over 36 million citations for biomedical literature, PubMed is the premier resource for medical research, scientific studies, and health information.

This integration allows you to:

  • Search for research articles using keywords, authors, journals, or advanced query syntax
  • Get complete article metadata including abstracts, authors, publication dates, citations, and links to the full article
  • Access full-text articles from PubMed Central (PMC) when available
  • Find related articles across NCBI databases
  • Match citations to PubMed IDs for verification and referencing
  • Convert between ID formats (PMID, PMC ID, DOI)

Setting up the PubMed integration

For Organization Owners (Team and Enterprise)

  1. Navigate to Admin settings > Connectors
  2. Click "Browse connectors"
  3. Click "PubMed"
  4. Click "Add to your team"

For Individual Claude Users

  1. Navigate to Settings > Connectors
  2. Find "PubMed"
  3. Click "Connect"

Learn about finding and connecting tools in Claude.

For Claude Code Users

  1. Connect PubMed in Claude by following the steps above
  2. Sign in to Claude Code with the same Claude account (run /login to switch accounts), then restart Claude Code
  3. Run /mcp and check that the connector appears in the claude.ai section of the list (if it isn't shown, select Show unused connectors at the end of that section)

Learn about using connectors from Claude in Claude Code.

Using the PubMed MCP with the Messages API

Developers can connect to the PubMed integration directly through Claude's Messages API using the MCP connector. This allows you to build applications that leverage PubMed search capabilities programmatically.

Requirements

An Anthropic API key

The beta header: anthropic-beta: mcp-client-2025-11-20

Setup

Example Request

python
import anthropic

client = anthropic.Anthropic()

response = client.beta.messages.create(
    model="claude-sonnet-5-5",
    max_tokens=4096,
    messages=[{"role": "user", "content": "Find recent papers on CRISPR gene editing in cancer treatment"}],
    mcp_servers=[{"type": "url", "url": "https://pubmed.mcp.claude.com/mcp", "name": "pubmed"}],
    tools=[{"type": "mcp_toolset", "mcp_server_name": "pubmed"}],
    betas=["mcp-client-2025-11-20"]
)

Common use cases

Search for Research Articles

Ask Claude to find articles on biomedical or scientific topics of interest. Example prompts:

Find recent studies about immunotherapy for melanoma

Show me research on CRISPR gene editing from the last month

Find literature related to a proposal or gene that I am working on

Get Article Details and Metadata

Retrieve comprehensive information about specific articles. Example prompts:

What are the most cited papers on this topic?

Find the most recent papers on this topic and summarize new contributions to the field?

Who were the authors for that study?

When was that paper published?

Access Full-Text Articles

For articles available in PubMed Central, retrieve the complete text of the articles to help with your research. Example prompts:

Compare the methods of these two papers

What were the shared conclusions across these papers, and where did they differ?

Read these papers and help me identify the most important conclusions for my hypothesis

Find Related Articles

Discover similar research across NCBI databases. Example prompts:

Find similar studies to this one

Compare the findings of this study to others in the field

Match Citations to PubMed IDs

Verify citations and find PubMed IDs from journal references. Example prompts:

Look up this citation: Smith J, Nature 2020, vol 52, page 811

Find the PubMed entry for this reference from my bibliography

I have a citation from a paper, can you find it in PubMed?

I would like to have a discussion about the paper associated with this PMID

Frequently asked questions

Is the PubMed integration free to use?

Yes! The integration is free for all Claude users. PubMed is a free public resource provided by the U.S. National Library of Medicine.

Can I access full-text articles for any paper?

PubMed only makes the full text of articles available if they are in PubMed Central (PMC). PubMed contains over 36 million citations with abstracts, but PMC contains approximately 8 million full-text articles. Where the full text of an article is not available, Claude can provide relevant metadata (title, authors, abstract) if available, and can also supply a link to the full article for your review.

How current is the data?

PubMed is updated daily with new research. The integration provides real-time access to the latest available data from the NCBI databases.

Does this work with other NCBI databases?

The integration primarily accesses PubMed and PubMed Central. However, you can discover related data from other NCBI databases (like Gene, Protein, and Nucleotide databases) by asking Claude to find connections. For example:

Find genes associated with this article

Show me protein sequences referenced in this paper

Are there any nucleotide sequences linked to this study?

Are there any rate limits I should know about?

Yes, the server has rate limits to comply with NCBI guidelines. If you receive a rate limit message, wait briefly and try again.

Where does the data come from?

All data comes from official NCBI sources, but may not reflect the most current/accurate data available from NLM: PubMed (the National Library of Medicine's MEDLINE database), PubMed Central (free full-text archive of biomedical literature), and the NCBI E-utilities API (official programmatic access to NCBI databases).

Privacy and Data Usage

  • The PubMed integration only accesses publicly available research articles
  • No personal health information or patient data is accessible through the integration
  • Your search queries are used only to retrieve relevant articles
  • All data comes from official NCBI sources

Additional Resources

Need More Help?

If you're experiencing issues with the PubMed integration or have questions not covered here, please contact Claude support or visit our help center for additional troubleshooting guides.