Loading

Using the Scholar Gateway Connector in Claude

Set up and use the Scholar Gateway integration by Wiley with Claude for access to over 3 million peer-reviewed scientific articles.

2 minClaude

The Scholar Gateway by Wiley integration provides authenticated access to the most relevant snippets of scientific research papers to utilize within Claude. This article explains how to set up and use the Scholar Gateway integration with Claude to accelerate your research workflows.

The Scholar Gateway integration relies upon Claude's ability to use remote connectors.

What this integration provides

Currently >3 million journal articles are available through Scholar Gateway with additional collections, databases and new articles being added all the time.

These datasets cover key STEM subjects including articles from a significant number of leading Life Sciences journals. Specifically, Scholar Gateway has over 300 Life Sciences journals that cover over 900,000 research articles.

Scholar Gateway (Beta) enables AI responses grounded in peer-reviewed sources with verifiable citations and DOI links.

Instead of relying on general AI knowledge, Scholar Gateway (Beta) searches current literature from Wiley journals and research databases to deliver evidence-backed answers with complete source metadata.

While the Beta currently provides access to Wiley content only, additional publisher sources will be added soon.

This enables you to verify that claims are backed with sourced research — ensuring your AI-assisted research meets professional research standards.

Who can access the Scholar Gateway integration

  • Existing subscribers to Wiley journals will need to upgrade their subscription following a trial period to allow AI access.
  • New subscribers will need to subscribe subject to a trial period.

More details on accessing the integration can be found in Wiley’s MCP Server Documentation.

Setting up the Scholar Gateway integration

For Organization Owners (Team and Enterprise)

  1. Navigate to Admin settings > Connectors
  2. Click "Browse connectors"
  3. Click “Scholar Gateway”
  4. Click “Add to your team”

For Individual Claude Users

  1. Navigate to Settings > Connectors
  2. Click “Connect”
  3. Follow the instructions to authenticate with your Wiley account

Learn about finding and connecting tools.

For Claude Code Users

  1. Connect Scholar Gateway in Claude by following the steps above
  2. Sign in to Claude Code with the same Claude account (run /login to switch accounts), then restart Claude Code
  3. Run /mcp and check that the connector appears in the claude.ai section of the list (if it isn't shown, select Show unused connectors at the end of that section)

Learn about using connectors from Claude in Claude Code.

Technical details of the Scholar Gateway integration can be found in Wiley’s MCP Server Documentation.

Common use cases

  • Enhanced literature review when planning experiments and research plans, to efficiently identify, summarize, and evaluate relevant literature as individual articles or in aggregation, enabling new ways of doing research and delivering reliable and cited insights in seconds.
  • Information on latest research in a certain field of medicine or pharmaceuticals.