Loading

Using the Synapse.org Connector in Claude

Set up and use the Synapse.org integration with Claude to discover biomedical data and explore project structures across the Synapse platform.

15 minClaude

The Synapse.org integration by Sage Bionetworks allows researchers to discover biomedical data across all of Synapse, see the structure of projects, and retrieve information on their data assets for authorized users. This article explains how to set up and use the Synapse.org integration with Claude to advance your research and analysis workflows.

The Synapse.org integration relies upon Claude's ability to use remote connectors.

What this integration provides

Services include search and (meta)data retrieval services. Data access will be governed by the access controls defined for each project. Some data are publicly available, while others require approval from Synapse’s governance team prior to access.

Who can access the Synapse.org integration

More details on accessing the integration can be found in Synapse’s MCP Server Documentation.

Setting up the Synapse.org integration

For Organization Owners (Team and Enterprise)

  1. Navigate to Organization settings > Connectors
  2. Use the Add button to browse all available connectors, then find Synapse.org and add it for your team

For Individual Claude Users

  1. Open Synapse.org in the connectors directory
  2. Connect it to Claude
  3. Follow the instructions to authenticate with your Synapse.org account

Learn about finding and connecting tools in Claude.

For Claude Code Users

  1. Connect Synapse.org in Claude by following the steps above
  2. Sign in to Claude Code with the same Claude account (run /login to switch accounts), then restart Claude Code
  3. Run /mcp and check that the connector appears in the claude.ai section of the list (if it isn't shown, select Show unused connectors at the end of that section)

Learn about using connectors from Claude in Claude Code.

Technical details of the Synapse.org integration can be found in Synapse’s MCP Server Documentation.

Common use cases

  • Search for reusable scientific data across all of the Synapse.org platform

    Find RNA-seq datasets related to Alzheimer's disease in Synapse

    Search Synapse for single-cell transcriptomics datasets

    Find genomic sequencing data for plexiform neurofibromas in the NF Data Portal

  • Authorized users can see hierarchy of folders, files, tables, datasets within projects to help organize and monitor data assets

    Explain the files and folders in the public AACR Project GENIE project

    Give me a quick overview of the data assets in the SEA-AD challenge project with agentic track (syn66496696)?

  • Get custom metadata of entities in Synapse

    What are the annotations and metadata for file syn4553239?

    Show me the custom metadata fields for dataset syn66364675

  • Get provenance information for entities in Synapse to help understand past data processing

    What's the processing history for file syn51543273?

    Show me the data lineage and upstream dependencies for the dataset syn68719289