The ToolUniverse MCP gives Claude access to a library of 600+ vetted scientific tools to explore large hypothesis spaces, compare competing hypotheses, and iterate through fast-to-slow cycles of analysis. This article explains how to set up and use the ToolUniverse integration with Claude.
The ToolUniverse integration is available as a desktop extension in the Claude Desktop App (download here(opens in new tab)), and it relies upon Claude's ability to use local connectors via a desktop extension(opens in new tab).
About the ToolUniverse integration
ToolUniverse is an ecosystem for building AI scientists and AI agents for science that work with researchers to generate hypotheses, turn them into executable research plans, run scientific tools, and continually update analyses. It targets research at scale to reimagine scientific discovery: AI scientists explore large hypothesis spaces, compare competing hypotheses, and iterate through fast-to-slow cycles of analysis instead of producing one-off summaries.
ToolUniverse standardizes tool use. It lets AI scientists discover and execute tools via local Python functions and remote services served through MCP. This design makes every step inspectable: AI scientists compose end-to-end workflows that connect datasets, models, and analysis pipelines and record inputs and outputs before they choose the next action. In human-AI collaboration, ToolUniverse supports a continuous loop of hypothesis generation, information-seeking tool calls, execution of research objectives, and refinement of internal models as new experimental data arrive and insights are generated.
Data sets and services available in this integration
Disclaimer from ToolUniverse: ToolUniverse provides access to third-party scientific databases and services. All copyrights and intellectual property rights for the data, content, and services listed below belong to their respective original sources and owners. ToolUniverse acts solely as an integration platform and bears no responsibility for the accuracy, completeness, or continued availability of these external resources.
ToolUniverse provides access to a comprehensive ecosystem of scientific resources:
Biological Databases and Biological Foundation Models
- UniProt - Complete protein knowledge database
- Ensembl - Genomic data and annotations
- RCSB PDB - Protein structure database
- ChEMBL - Bioactive molecules and drug discovery database
- NCBI databases - GenBank, RefSeq, SNP database
- Gene Ontology - Biological process, function, and location annotations
- ESM - Protein language models
- TranscriptFormer - Single-cell foundation models
Chemical and Drug Databases
- PubChem - Chemical structures and biological activities
- DrugBank - Drug and drug target database
- ChEMBL - Bioactive drug-like small molecules
- FDA databases - Drug approval, drug prescribing information, adverse events, drug indications and contraindications, drug interactions
- ClinicalTrials.gov - Clinical trial information
Literature and Knowledge Bases
- PubMed - Biomedical literature database
- Semantic Scholar - AI-powered literature analysis
- Europe PMC - Open access biomedical literature
- OpenAlex - Comprehensive scholarly works database
- Crossref - DOI registration and metadata
- OpenTargets - Insights for systematic drug target selection
Genomic and Health Data
- GTEx - Tissue-specific gene expression
- GWAS Catalog - Genome-wide association studies
- ClinVar - Genetic variation and disease relationships
- OMIM - Online Mendelian Inheritance in Man
- TCGA - Cancer genomics data
Research Tools and APIs
- OpenTargets - Target-disease associations
- STRING - Protein-protein interaction networks
- KEGG - Pathway and disease information
- Reactome - Biological pathway database
- InterPro - Protein families and domains
AI Models, AI agents, Foundation and Generative Models, Visualizations and Scientific Workflows
- AlphaFold - Protein structure prediction
- BLAST - Sequence similarity searching
- ADMET-AI - Drug property prediction models
- ChemTools - Chemical informatics utilities
- Visualization tools - Molecular and data visualization
Who should use the ToolUniverse integration
Research Scientists and Academics
Accelerate hypothesis generation, automate literature reviews, perform complex multi-database analyses, and scale research capabilities to emerging experimental and AI-human collaboration platforms.
Pharmaceutical and Biotech Companies
Streamline drug development pipelines, enhance target identification, improve compound design and optimization, virtual drug screening, and accelerate report generation and target assessment, de-risking and validation.
Healthcare Organizations
Power precision medicine initiatives, support clinical trial design and optimization with patient selection, facilitate pharmacogenomics research, and improve patient stratification strategies, extract prognostic and predictive biomarkers from multimodal healthcare datasets.
Data Scientists, ML Engineers, Platform and Infrastructure Engineers
Access to domain-specific tools without custom development, rapid prototyping of AI agents for science, and integration of scientific data into ML workflows.
Government and Regulatory Agencies
Enhanced regulatory decision-making, improved adverse event analysis, accelerated drug approval processes, and comprehensive safety monitoring.
Who can access the ToolUniverse integration
ToolUniverse is open source under the Apache License 2.0, allowing free access to all features in ToolUniverse. The source code is available on GitHub(opens in new tab).
For more details on accessing the integration, see ToolUniverse’s MCP Server Documentation(opens in new tab).
Setting up the ToolUniverse integration
The ToolUniverse integration is available as a desktop extension in the Claude Desktop App (download here(opens in new tab)). For Organization Owners (Team and Enterprise), setting up the integration involves making the extension available to your organization. For individual users, setting up the integration involves installing the extension from inside the Claude Desktop App.
For Organization Owners (Team and Enterprise)
If your organization uses the Desktop Extension Allowlist (i.e., restricts which Desktop Extensions users can access)…
- Navigate to Admin settings > Connectors
- Click “Desktop” tab at the top
- Confirm that “Allowlist” it toggled on
- Click the “Browse” button
- In the search field, type “ToolUniverse”
- Click on ToolUniverse
- Click “Add to your team”
- Instruct your team to download the Claude Desktop App(opens in new tab) to access the integration by following the instructions below for Individual Claude Users
If your organization does not use the Desktop Extension Allowlist (i.e., does not restrict which Desktop Extensions users can access)…
- Navigate to Admin settings > Connectors
- Click “Desktop” tab at the top
- Confirm that “Allowlist” it toggled off
- If the Allowlist is toggled off, all users in your organization will already be able to access the Desktop Extension directory using the instructions below for Individual Claude Users
For Individual Claude Users
- Download the Claude Desktop App(opens in new tab)
- In the Claude Desktop App, navigate to Settings > Extensions
- Click “Browse extensions”
- Click “ToolUniverse”
- Click “Install”
Learn about installing desktop extensions from the directory(opens in new tab).
For Claude Code Users
Follow the ToolUniverse guide for Claude Code(opens in new tab).
For technical details of the ToolUniverse integration, see ToolUniverse’s MCP Server Documentation(opens in new tab).
Example use cases
Drug Discovery and Therapeutic Development
- Therapeutic discovery and target-to-candidate workflows
- Sample Prompt:
Identify targets for hypercholesterolemia, prioritize one using evidence from OpenTargets and literature, then screen known drugs and close analogs, and rank candidates by predicted binding and ADMET tradeoffs. Provide intermediate evidence and a final shortlist.
- Workflow: ToolUniverse-powered AI scientists:
- Query disease-target associations using OpenTargets API
- Retrieve protein structures from RCSB PDB
- Analyze molecular interactions with ChEMBL compound data
- Predict binding affinities using integrated ML models
- Generate research hypotheses for therapeutic development
Human Genetics and Genomic Research
- Human genetics to mechanism (variant-to-gene-to-pathway)
- Sample Prompt:
From GWAS hits for type 2 diabetes, map variants to candidate genes, summarize functional annotations and tissue expression, and return enriched pathways with supporting references and links to primary sources.
- Workflow: ToolUniverse-powered AI scientists:
- Search GWAS catalog for disease-associated genetic variants
- Map SNPs to genes using Ensembl and NCBI databases
- Retrieve functional annotations from Gene Ontology
- Analyze tissue-specific expression using GTEx data
- Identify biological pathways using KEGG and Reactome
Literature and Multimodal Evidence Synthesis
- Sample Prompt:
Search PubMed and Europe PMC for recent CRISPR off-target detection methods, extract key experimental settings and reported failure modes, and produce a structured comparison table with citations.
- Workflow: ToolUniverse-powered AI scientists:
- Multi-database literature searches (PubMed, Europe PMC, bioRxiv)
- Automated paper summarization and key finding extraction
- Citation network analysis using Semantic Scholar
- Trend identification through temporal analysis
- Cross-referencing with clinical trial data from ClinicalTrials.gov
Chemical and Molecular Analysis
- Sample Prompt:
Using ToolUniverse's OpenFDA and ADMET-AI tools, analyze the molecular properties of FDA-approved drugs for hypertension, predict their ADMET profiles, and identify potential side effect patterns.
- Workflow: ToolUniverse-powered AI scientists:
- Query FDA drug databases for approved medications
- Calculate molecular descriptors and properties
- Predict pharmacokinetic profiles using ADMET-AI models
- Analyze structure-activity relationships
- Identify potential drug repurposing opportunities
Scientific Discovery and Automation for Multi-Tool Studies
- Sample Prompt:
Build a reusable workflow that runs multiple literature searches in parallel, consolidates results, and produces a reproducible report. Return the workflow as a composed tool with clear inputs and outputs. Using ToolUniverse's UniProt, PRIDE, and KEGG pathway tools, design a complete proteomics workflow: from protein identification using mass spectrometry data to functional analysis and pathway mapping.
- Workflow: ToolUniverse-powered AI scientists:
- Integrate multimodal proteomics databases (UniProt, PRIDE)
- Automate data processing and quality control of proteomics readouts
- Annotate protein functions and perform pathway analysis
- Complete statistical analyses and generate interactive visualizations
- Generate reports with summaries
Demos and Documentation
Live Demonstrations
- Interactive Web Platform: AIScientist.Tools(opens in new tab) - Live tool discovery and execution interface for exploring 700+ scientific tools
- Video Demonstrations: Available on YouTube(opens in new tab)
- GitHub Repository: ToolUniverse on GitHub(opens in new tab) - Complete source code, documentation, and community with 797+ stars
Documentation and Tutorials
Documentation is available at ToolUniverse Documentation(opens in new tab) covering installation, usage, and advanced features, including a quick start tutorial for 5-minute setup and immediate experimentation with scientific tools, and guides for integration with large language models, AI agents, and reasoning models.
Community Resources
Access community resources through our Slack Community(opens in new tab) for peer support and collaboration, and GitHub Issues(opens in new tab) for reporting bugs and requesting features.