Loading

What does AI know about me?

People sometimes ask AI things they wouldn't broadcast, like medical questions, money worries, and emails they're nervous to send. So when you give it details, what does it actually know?

5 min
Loading

People sometimes ask AI things they wouldn't broadcast, like medical questions, money worries, and emails they're nervous to send. So when you give it details, what does it actually know? This video shows how your information travels through the four places it can end up. Some of what you share lasts only as long as the conversation. Some of it persists inside the product. A little of it could reach further. At every point along the way, there's usually a setting that puts you in control.

Learn more: How AI works