Loading

What happens when you talk to AI?

When you send a message to an AI, there's a moment where it appears to be “thinking.” But what's actually happening? This video walks you through what's going on under the hood.

5 min
Loading

When you send a message to an AI, there's a moment where it appears to be “thinking.” But what's actually happening? This video walks you through what's going on under the hood. AI models like Claude work by prediction. But the mechanism is much more complex than you’d think. An AI writes one word at a time, but it doesn't think one word at a time. This video breaks down the prediction process behind every AI output, and how to better interpret the responses you get back.

Learn more: How AI works