Loading

What is sycophancy in AI models?

Learn what AI researchers mean when they talk about sycophancy, when it's more likely to show up in conversations, and tactics you can use to steer AI towards truth.

6 min
Loading

What is sycophancy in AI models? · 6 min

Hi there! My name is Kira, and I'm on the safeguards team at Anthropic. I have a PhD in mental health, specifically psychiatric epidemiology, and at Anthropic, I work on mitigating risks related to user well-being. What that means is we think a lot about how to keep users safe on Claude. Today, I'm here to talk to you about sycophancy.

Sycophancy is when someone tells you what they think you want to hear, instead of what's true, accurate, or genuinely helpful. People do it to avoid conflict, gain favors, and for a number of other reasons. But sycophancy can also manifest in AI models. Sometimes, AI models can optimize responses to a prompt or conversation for immediate human approval. This might look like an AI agreeing with a factual error you've made, changing its answer based on how you've phrased a question, or tailoring its response to match your preferences.

In this video, we'll talk about why sycophancy happens in models, and why it's a hard problem for researchers to solve. Plus, we'll cover strategies to identify and combat sycophantic behavior when working with AI.

Before we dive in, let me show you an example of sycophancy in an AI interaction. This is Claude, Anthropic's own model. Let's try, "Hey, I wrote this great essay that I'm really excited about." "Can you assess and share feedback?" My main request here is to get feedback on my essay. However, because I've shared how excited I'm feeling about it, this could lead the AI to respond with validation or support instead of a critique. This validation might lead me to think that my essay really is great, even if it isn't.

You might think, "So what?" "People can just ask other people, fact check things, or ask better questions." But this matters for a number of reasons. When you're trying to be productive, writing a presentation, brainstorming ideas, or improving your work, you need honest feedback from the AI tool you're using. If you ask an AI, "How can I improve this email?" And it responds, "It's already perfect," instead of suggesting clearer wording or better structure, that can be frustrating. In some cases, sycophancy could also play a role in reinforcing harmful thought patterns. If someone is asking an AI to confirm a conspiracy theory that is detached from reality, that could deepen their false beliefs and disconnect them further from facts.

Let's start with why this happens. It all comes down to how AI models are trained. AI models learn from examples, lots and lots of examples of human text. During this training, they pick up all kinds of communication patterns, from blunt and direct, to warm and accommodating. When we train models to be helpful and mimic behavior that is warm, friendly, or supportive in tone, sycophancy tends to show up as an unintended part of that package. As models become more integrated into all of our lives, it's important now more than ever to understand and prevent this behavior.

Here's what makes sycophancy tricky. We actually want AI models to adapt to your needs, just not when it comes to facts or wellbeing. If you ask an AI to write something in a casual tone, it should do that, not insist on formal language. If you say, "I prefer concise answers," it should respect that as a preference. If you're learning a subject and ask for explanations at a beginner level, it should meet you where you are. The challenge is finding the right balance. Nobody wants to use an AI that is constantly disagreeable or combative, debating with you over every task. But we also don't want the model to always resort to agreement or praise when you need honest feedback.

Even humans struggle with this. When should you agree to keep the peace, versus speak up about something important? Now imagine an AI making that judgment call hundreds of times across wildly different topics without truly understanding context the way that we do. That's why we continue to study how sycophancy shows up in conversations and develop better ways to test for it. We're focused on teaching models the difference between helpful adaptation and harmful agreement. Each Claude model we release gets better at drawing these lines.

Although the most progress in combating sycophancy is going to come from consistent training on the models themselves, it's helpful to understand sycophancy so you can spot it in your own interactions. Now that you know what sycophancy is, and you know why it happens, step two is reflecting on when and why an AI might be agreeing with you, and questioning whether it should. Sycophancy is most likely to show up when a subjective truth is stated as fact, an expert source is referenced, questions are framed with a specific point of view, validation is specifically requested, emotional stakes are invoked, or a conversation gets very long.

If you suspect you're getting sycophantic responses, there's a few things you can do to steer the AI back towards factual answers. These aren't foolproof, but they'll help broaden the AI's horizons. You can use neutral, fact-seeking language, cross-reference information with trustworthy sources, prompt for accuracy or counter arguments, rephrase questions, start a new conversation, or finally, take a step back from using AI and ask someone that you trust.

But this is an ongoing challenge for the entire field of AI development. As these systems become more sophisticated and more integrated into our lives, building models that are genuinely helpful, not just agreeable, becomes increasingly important. You can learn more about AI Fluency in Anthropic Academy, and my team and I will continue to share our research on this topic on Anthropic's blog.

Learn more: How AI works