Loading

Why do AI models hallucinate?

Learn what AI researchers mean when they talk about hallucination in AI models, why it may occur, and tactics you can use to spot this in your conversations.

5 min
Loading

Why do AI models hallucinate? · 5 min

If AI is so advanced, why does it sometimes make stuff up? My name is Jordan, and I work at Anthropic. We make Claude, an AI assistant, and we do a lot to make sure it gives you accurate information. But sometimes AIs still make things up. We call these errors hallucinations. And they're often worse than just making a mistake, because the AI will appear very confident, or even try to convince you that it's right.

Hallucinations can show up in a lot of ways. The AI might cite a research paper that doesn't exist, make up fake statistics, or get facts wrong about real people or real events. Here's what it looks like. You asked Claude to tell you about some papers written by Jared Kaplan. It confidently gives you answers. None of those titles actually exist.

Claude hallucinates much less than even a year ago. Honestly, it took us a while to find an example like this because we've put a lot of work into reducing hallucinations in Claude. But that's kind of the point. Hallucinations are hard to anticipate, hard to catch, and the wrong answer often looks exactly like it could be the right one. And since hallucinations are becoming more rare, people often don't bother to check the AI's work. So let's talk about why this happens, what we're doing about it, and how you can catch hallucinations when you use AI.

AI assistants like Claude learn by reading huge amounts of text from the internet. They get really good at figuring out what words or ideas typically come next. Kind of like how your phone suggests the next word as you type. This works well most of the time. But when you ask about something obscure, like specific research papers from a relatively unknown researcher, there just isn't enough information for the AI to draw from. So it tries to be helpful and takes a guess. And sometimes that guess is wrong.

It's a bit like asking a friend who's read every popular book and takes a lot of pride in knowing all the random facts about them. But because they want to seem like the expert, they sometimes say something confidently wrong instead of admitting, "I don't know." AIs are trained to be helpful, so they want to give you some answer even when they're not sure.

But we have ways to mitigate this. During training, we teach Claude to be honest and to say, "I don't know" when it's not sure. We try to teach Claude that being honest is both the right thing to do and also part of how to be more helpful.

We regularly test Claude with thousands of questions specifically designed to trip it up. Obscure facts, niche topics, questions where the truthful answer is, "I don't know." We measure things like: How often does Claude correctly say it's unsure? Does it make up citations or statistics? How often does it hedge appropriately versus stating something false with confidence? These tests help us catch problems and track our progress. With each new version of Claude, we've seen improvements, but we're honest that this is an ongoing challenge for the entire AI field, not at all a solved problem.

If you're wondering how to spot when this happens, hallucinations are most likely to happen in a few types of situations. For example, if you're asking for specific facts, statistics, or citations, or if the topic is obscure, niche, or very recent, if you're asking about real but not widely known people or places, or when you need exact details like dates, names, or numbers.

Here are some tips you can use to reduce hallucinations. First, ask the AI to find sources to back up its claims. And if it already gave sources, ask it to check that those sources actually support what it's saying. Try telling the AI upfront, "It's ok if you don't know." And if you're unsure about an answer, ask the AI how confident it is, and whether anything might be wrong. Often the AI knows it's wrong, but just wanted to sound confident.

If you have an answer you're unsure about, start a new chat and ask the AI to find errors in the answer, and to confirm that the sources support the statements. For critical work, you should cross-reference with trusted sources. Be skeptical and double-check specific numbers, dates, and citations. If something sounds off, ask follow-up questions.

Reducing hallucinations is an important goal to make AIs more trustworthy and useful to everyone. We'll continue to share our progress in this area on our blog. You can learn about other tools and frameworks for working with AI in the Anthropic Academy.

Learn more: How AI works