Loading

Write a prompt your app can ship

Give Claude the details your prompt is missing, so it can write a reply your app can use.

10 minClaude Platform

When your app sends Claude's reply straight to a user, nobody checks it first. Whatever Claude writes is what the user gets. So Claude needs to know where the reply goes, how it should look, and what to leave out.

To make a prompt clear and direct, give Claude those three things: context, the output format you want, and constraints. Each one answers a question that a new colleague would ask you before starting the task.

A prompt that leaves Claude guessing

Say a dentist's booking app texts each patient a reminder the day before their visit. The app sends Claude a one-line task and four lines of data, then texts the patient whatever comes back. Here's the prompt for one patient:

Write a reminder for this appointment.

Patient: Dana Okafor
Date: Thursday, March 12
Time: 2:30 PM
Treatment: Root canal, second visit

Claude sent back this reply. It's shown as raw text, so you can see every character the app would send:

**Appointment Reminder**

Hi Dana,

This is a friendly reminder of your upcoming dental appointment:

**Date:** Thursday, March 12
**Time:** 2:30 PM
**Treatment:** Root canal (second visit)

**Before your visit:**
- Please arrive about 10 minutes early.
- Eat a light meal beforehand, since your mouth may be numb for a few hours afterward.
- Continue taking any medications as prescribed unless your dentist has told you otherwise.
- Let us know if you've had any pain, swelling, or issues with your temporary filling since your last visit.

If you need to reschedule or have any questions, please call us at [phone number] at least 24 hours in advance.

We look forward to seeing you!

[Practice Name]

The app would text all of that to Dana, and much of it doesn't belong on her phone:

  • The asterisks and hyphens are Markdown syntax for bold text and a list. A phone shows them as plain characters.
  • The tips on eating and arriving early are advice about the visit, and advice should come from the dentist.
  • "Root canal (second visit)" can show on Dana's locked phone, where other people can see it.
  • "[phone number]" and "[Practice Name]" are blanks, and nobody fills them in before the text goes out.

Each of these faults traces back to something the prompt left out. It never says that the reminder is a text, that nobody checks it first, or that other people can see it on a locked phone. It doesn't say what the reminder should cover, and gives no practice name or phone number. So Claude wrote a general reminder and left blanks where it had no facts.

What you get back depends mostly on what you put in. Before you rework the wording of a prompt, give Claude the facts it's missing.

Ask what a colleague would ask

To find what's missing, picture handing the prompt to a colleague who has never seen the app. They have to write the reminder from the prompt alone. If they'd be confused, Claude will be too.

Before writing a word, the colleague would have questions for you. Each question points to one of three parts you can add to the prompt:

PartWhat it tells ClaudeWhat the colleague asks
ContextWhat the reply is for, where it goes, and who reads it"Is this a text or an email? Who is it from? Does anyone check it before it goes out?"
Output formatWhat the reply looks like, such as its length and whether it can use Markdown"How long should it be? Can it have bold text or a list?"
ConstraintsWhat the reply must stick to or leave out"Should it name the treatment? Should it give advice?"

Answer each of the colleague's questions in the prompt, in the part where it belongs.

Add context, format, and constraints

State the context as facts, and write the output format and constraints as instructions. Add the reason to any instruction whose purpose Claude couldn't guess.

The booking app's finished prompt below answers the colleague's questions in three paragraphs, one each for the context, the output format, and the constraints.

Try the prompt with and without each part. Every reply is a real one, recorded from Claude for that exact prompt.

Loading

Try it on a new prompt

Now make a prompt clear and direct yourself. Say a weather app sends Claude's reply as written, in a push notification that people read on their lock screen at 7 AM. The app's prompt gives Claude only a one-line task and some data:

Write a notification for this forecast.

City: Portland
Morning: cloudy, 48°F
Afternoon: heavy rain from 3 PM
Wind: gusts to 35 mph

Think about what a colleague who has never seen this app would ask you. Then pick the context, the output format, and the constraints that answer those questions. After each pick, read why it's right or wrong.

Quick check

The weather app's prompt says only "Write a notification for this forecast." Which line would you add to give Claude context?

Quick check

The notification has to fit on a lock screen. Which line would you add as the output format?

Quick check

The same prompt runs every morning, with a new forecast each day. Which line would you add as a constraint?

Where to go next

Whenever a reply needs fixing before your app can use it, look for the question your prompt left unanswered. To fix the prompt in your own code, work through it step by step:

  1. Picture a colleague who has never seen your app, and think of what they'd ask before doing the task.
  2. In the prompt, answer each question as context, output format, or constraints. State the context as facts, and add the reason to any instruction whose purpose Claude couldn't guess.
  3. Send the new prompt with several inputs from your app.
  4. Read each reply as raw text, so you can see every character your app would send. Look for the faults you set out to fix, such as Markdown your app can't show, a blank nobody fills in, or a detail your users shouldn't see.

If a fault is still there, find the question the prompt still leaves open, and answer it too.

Reading a few replies can't tell you how well the prompt works across all your app's inputs. For that, you need an eval, a test on your own cases that gives you a number to decide from. From here, take the Introduction to evals course.