What is an AI diligence statement?
An AI diligence statement is a transparent acknowledgment of AI's role in your work, paired with your commitment to taking responsibility for the final output. Think of it as the "methods section" for your AI collaboration: it explains what AI did, what you did, and how you verified the result. Learn more about Diligence and the 4D framework for AI Fluency here(opens in new tab).
Here’s an example for this tutorial:
Why write one?
AI use in professional work is becoming common, but norms around disclosure are still forming. In many fields, especially regulated industries like life sciences, finance, and education, transparency about AI involvement is increasingly expected or required.
A good AI diligence statement does several things at once. It builds trust with your audience by showing you are thoughtful about how you use AI. It demonstrates professional judgment by documenting your verification process. It protects you by creating a clear record of your role in the final output. And it contributes to organizational learning by making AI use visible so teams can develop shared standards. For organizations to become fluent with AI, transparency is key. If it feels scary to disclose AI use, it’s unlikely the environment will be conducive to transformation. You can learn more about the importance of diligence in this video(opens in new tab) from our AI Fluency: Framework and foundations course.
Anatomy of a strong AI diligence statement
Strong AI diligence statements share a few characteristics. They are specific about what AI was used for, they describe the human review process, and they make clear who is accountable for the final product.
Five elements to include
-
What AI assisted with. Name the specific tasks: drafting, research synthesis, data analysis, editing, formatting. Vague language like "AI contributed to this work" doesn't tell your reader anything useful.
-
Which AI tool you used. Identify the model or platform. "Claude" is more informative than "an AI assistant." If you used multiple tools, say so.
-
What you reviewed and your general involvement. How did you drive the process with AI? How did you give the AI feedback and give it the right context? Describe your verification process. Did you fact-check claims against primary sources? Cross-reference statistics? Have a colleague review the output? The specifics matter.
-
What you changed. Note where you applied your own expertise to revise, add to, or override AI-generated content. This is where your professional judgment is most visible.
-
Who is responsible. Affirm that you stand behind the final output. This is the accountability piece that turns a disclosure into a commitment.
Creating an AI diligence statement with AI
You can use any AI tool to help you draft an AI diligence statement for a project where AI played a role. The process takes about 10 minutes and works best when you bring specifics about your project and your review process.
Step 1: Describe the project and AI's role
Start by telling AI about your project and how you used AI in it. Be specific about the tasks. The more detail you provide here, the more precise and useful the resulting AI diligence statement will be.
Example prompt:
I need to write an AI diligence statement for a competitive landscape analysis I just completed. Here's how I used AI in the process: I used Claude to synthesize publicly available information about five competitor companies in the oncology therapeutics space. Specifically, I asked Claude to summarize each company's pipeline status, recent clinical trial results, and strategic partnerships based on information I provided from SEC filings, press releases, and published trial data. I then reviewed each summary against the original source documents, corrected two instances where Claude mischaracterized the phase of a clinical trial, added our internal team's strategic interpretation that Claude wouldn't have access to, and restructured the competitive positioning section based on conversations with our BD team. Please draft an AI diligence statement I can include at the end of this report. Keep it concise but specific.
Step 2: Review and refine the draft
The AI tool you’ve selected will produce a first draft. Review it to make sure it accurately describes your process. Common things to refine include adjusting the scope (did it capture all the tasks you described, or miss some?), adding specific details about your verification steps, and making sure the statement reflects your field's norms and expectations.
Example follow-up prompt:
This is close, but I want to add that our VP of Clinical Development also reviewed the trial data summaries before I finalized the report. And can you make the language about my corrections more specific? I want to note that the corrections were about trial phase classifications, not about the underlying data.
Step 3: Adapt for your audience
Different audiences need different levels of detail. An AI diligence statement in an internal strategy document might be brief, while one accompanying a regulatory submission should be thorough. Ask AI to adjust.
Example prompt:
Can you create two versions of this AI diligence statement? One for the full internal report (2-3 paragraphs with specific details about the review process) and one shorter version for the executive summary slide deck (2-3 sentences that capture the essentials).
Step 4: Verify the AI diligence statement itself
This is an important step that's easy to skip. Read the AI diligence statement carefully and make sure it accurately represents what happened. If the statement says you "verified all citations," make sure that's true. If it says you "cross-referenced with primary sources," confirm that's what you actually did. Your AI diligence statement is itself a claim about your process, and it needs to be accurate.
Building an organizational culture of diligence
Diligence statements only work if people feel safe writing them. If disclosing AI use feels risky, whether because of unclear policies, judgment from colleagues, or fear that it diminishes the perceived value of their work, people will either stop using AI or stop being honest about it. Both outcomes are worse than transparent use.
Leaders set the tone here. When a manager includes a diligence statement on their own deliverables, it signals that disclosure is a professional norm, not an admission of weakness. When a team lead shares how AI helped them draft a strategy document and what they changed during review, it gives others a concrete model to follow. Transparency is contagious, but it has to start somewhere visible.
A few practical steps for organizations:
-
Make diligence statements part of your templates and workflows rather than an afterthought.
-
Celebrate thorough disclosures the same way you'd celebrate thorough methods sections in research.
-
Avoid policies that treat AI use as inherently suspect. The goal is responsible use, and responsibility requires honesty. If your culture penalizes honesty, you won't get responsibility either.
Frequently asked questions about AI diligence statements
-
How do I trust what AI gives me? AI is capable, but it does have limitations. The key is to adjust your level of scrutiny based on what you're asking, what the stakes are, and how verifiable the output is. Ask for sources and check them. Run the same question multiple ways and look for consistency. For document-based tasks, ask the AI to quote directly from source material rather than paraphrase. Check out our videos on hallucination and bias for a deeper dive.
-
Do I have to stand behind everything I make with AI? You can use AI for many different reasons and many different use cases. You decide if you stand behind it. For example, you might say “I asked Claude to summarize this article. Here’s the summary; read it with discernment.” In that way, the diligence statement helps you signal how other people should approach the work and giving you the flexibility to decide the level of review provided to all tasks you conduct with AI. Every aspect of AI Fluency, including this one, is about putting you in the driver’s seat.
-
What if my organization doesn’t have a policy on AI disclosure? That's actually a good reason to start writing diligence statements now. You'll be establishing a personal standard of transparency, and your practice can inform the organizational policy when it comes. Share your approach with your manager or team. Early adopters often end up shaping the norms.
-
Does including an AI diligence statement on my work make it seem less credible? The opposite, in most cases. A specific diligence statement demonstrates that you were thoughtful about your process, that you verified the output, and that you're confident enough in the result to describe exactly how it was made. Vague or absent disclosure is what erodes trust, especially if someone discovers the AI involvement later.
-
Can I reuse AI diligence statements across projects? You can use a consistent structure, but the content should be specific to each project. A template that you fill in with project-specific details (what AI did, what you reviewed, what you changed) is the right approach. A copy-pasted generic statement that doesn't describe your actual process provides very little value.
Wrapping up
Writing AI diligence statements and taking full responsibility for AI’s outputs is a key component of AI Fluency. Normalizing this practice will help ensure we all build intentional relationships with AI use in a variety of settings.
This tutorial is part of the AI Fluency effort at Anthropic. It was designed to help professionals develop practical, responsible approaches to AI collaboration. Learn more at Claude Academy(opens in new tab).